# How the agent loop works
Source: https://code.claude.com/docs/en/agent-sdk/agent-loop

Understand the message lifecycle, tool execution, context window, and architecture that power your SDK agents.

The Agent SDK lets you embed Claude Code's autonomous agent loop in your own applications. The SDK is a standalone package that gives you programmatic control over tools, permissions, cost limits, and output.

Both the TypeScript and Python SDKs bundle a native Claude Code binary, so most installs need no separate Claude Code install. See the [quickstart's install note](/docs/en/agent-sdk/quickstart) for the installs that do.

When you start an agent, the SDK runs the same [execution loop that powers Claude Code](/docs/en/how-claude-code-works#the-agentic-loop): Claude evaluates your prompt, calls tools to take action, receives the results, and repeats until the task is complete. This page explains what happens inside that loop so you can build, debug, and optimize your agents effectively.

## The loop at a glance

Every agent session follows the same cycle:

![Diagram of the agent loop: your prompt enters the agentic loop, where Claude evaluates and either requests tool calls, whose results feed back into another evaluation, or returns the final answer](https://mintcdn.com/claude-code/gL7ZNMqlDOLl_1GR/images/agent-loop-diagram.svg?fit=max\&auto=format\&n=gL7ZNMqlDOLl_1GR\&q=85\&s=53e12bb15123b266228eaf3f034231b0)

1. **Receive prompt.** Claude receives your prompt, along with the system prompt, tool definitions, and conversation history. The SDK yields a [`SystemMessage`](#message-types) with subtype `"init"` containing session metadata.
2. **Evaluate and respond.** Claude evaluates the current state and determines how to proceed. It may respond with text, request one or more tool calls, or both. The SDK yields one or more [`AssistantMessage`](#message-types) objects, one for each content block, such as a text block or a tool call request.
3. **Execute tools.** The SDK runs each requested tool and collects the results. Each set of tool results feeds back to Claude for the next decision. You can use [hooks](/docs/en/agent-sdk/hooks) to intercept, modify, or block tool calls before they run.
4. **Repeat.** Steps 2 and 3 repeat as a cycle. Claude continues calling tools and processing results until it produces a response with no tool calls.
5. **Return result.** The SDK yields a final [`AssistantMessage`](#message-types) with the text response (no tool calls), followed by a [`ResultMessage`](#message-types) with the final text, token usage, cost, and session ID.

A quick question such as "what files are here?" might take two or three [turns](#turns-and-messages): one or two calling `Glob`, then one responding with the results. A complex task such as "refactor the auth module and update the tests" can chain dozens of tool calls across many turns as Claude adjusts after each result.

## Turns and messages

A turn is one pass through the loop: Claude produces output, and if it includes tool calls, the SDK executes them and the results feed back to Claude automatically. This happens without yielding control back to your code. Turns continue until Claude produces output with no tool calls, at which point the loop ends and the final result is delivered.

Consider what a full session might look like for the prompt "Fix the failing tests in auth.ts".

First, the SDK sends your prompt to Claude and yields a [`SystemMessage`](#message-types) with the session metadata. Then the loop begins:

1. **Turn 1:** Claude calls `Bash` to run `npm test`. The SDK yields an [`AssistantMessage`](#message-types) with the tool call, executes the command, then yields a [`UserMessage`](#message-types) with the output (three failures).
2. **Turn 2:** Claude calls `Read` on `auth.ts` and `auth.test.ts`. The SDK yields an `AssistantMessage` for each call and returns the file contents.
3. **Turn 3:** Claude calls `Edit` to fix `auth.ts`, then calls `Bash` to re-run `npm test`. All three tests pass. The SDK yields an `AssistantMessage` for each call.
4. **Final turn:** Claude produces a text-only response with no tool calls: "Fixed the auth bug, all three tests pass now." The SDK yields a final `AssistantMessage` with this text, then a [`ResultMessage`](#message-types) with the same text plus cost and usage.

That was four turns: three with tool calls, one final text-only response.

You can cap the loop with `max_turns` / `maxTurns`. Count each turn with tool calls, plus one for the final text-only response. Without that extra turn, the run ends with a `ResultMessage` of subtype `error_max_turns` and no final response. For example, `max_turns=2` in the loop above would have stopped before the edit step. You can also use `max_budget_usd` / `maxBudgetUsd` to cap turns based on a spend threshold.

Without limits, the loop runs until Claude finishes on its own, which is fine for well-scoped tasks but can run long on open-ended prompts ("improve this codebase"). Setting a budget is a good default for production agents. See [Turns and budget](#turns-and-budget) below for the option reference.

## Message types

As the loop runs, the SDK yields a stream of messages. Each message carries a type that tells you what stage of the loop it came from. The five core types are:

* **`SystemMessage`:** session lifecycle events. The `subtype` field distinguishes them:

  * `"init"`: session metadata for the run. When a `SessionStart` or `Setup` hook runs during session startup, its [hook lifecycle messages](/docs/en/agent-sdk/typescript#sdkhookstartedmessage) arrive before the `init` message
  * `"compact_boundary"`: fires after [compaction](#automatic-compaction)
  * `"informational"`: plain-text status banners from the loop
  * `"worker_shutting_down"`: the host is exiting or Remote Control disconnected

  In TypeScript, each subtype other than `"init"` is its own type in the [`SDKMessage` union](/docs/en/agent-sdk/typescript#sdkmessage) rather than a subtype of `SDKSystemMessage`.
* **`AssistantMessage`:** emitted for each content block in Claude's responses, including the final text-only one. Each carries a single content block, such as text or a tool call, and the messages from one response share a message ID.
* **`UserMessage`:** emitted after each tool execution with the tool result content sent back to Claude. Also emitted for any user inputs you stream mid-loop.
* **`StreamEvent`:** only emitted when partial messages are enabled. Contains raw API streaming events (text deltas, tool input chunks). See [Stream responses](/docs/en/agent-sdk/streaming-output).
* **`ResultMessage`:** marks the end of the agent loop. Contains the final text result, token usage, cost, and session ID. Check the `subtype` and `is_error` fields to determine whether the task succeeded, failed, or hit a limit. A small number of trailing system events, such as `prompt_suggestion`, can arrive after it, so iterate the stream to completion. See [Handle the result](#handle-the-result).

These five types cover the full agent loop lifecycle. Both SDKs also yield observability events such as rate-limit status and task notifications that are not required to drive the loop. See the [Python message types reference](/docs/en/agent-sdk/python#message-types) and [TypeScript message types reference](/docs/en/agent-sdk/typescript#message-types) for the complete lists.

### Handle messages

Which messages you handle depends on what you're building:

* **Final results only:** handle `ResultMessage` to get the output, cost, and whether the task succeeded, failed, or hit a limit.
* **Progress updates:** handle `AssistantMessage` to see what Claude is doing each turn, including which tools it called.
* **Live streaming:** enable partial messages (`include_partial_messages` in Python, `includePartialMessages` in TypeScript) to get `StreamEvent` messages in real time. See [Stream responses in real-time](/docs/en/agent-sdk/streaming-output).

How you check message types depends on the SDK:

* **Python:** check message types with `isinstance()` against classes imported from `claude_agent_sdk` (for example, `isinstance(message, ResultMessage)`).
* **TypeScript:** check the `type` string field (for example, `message.type === "result"`). `AssistantMessage` and `UserMessage` wrap the raw API message in a `.message` field, so content blocks are at `message.message.content`, not `message.content`.

> [accordion] Example: Check message types and handle results
>
> ```python Python theme={null}
> import asyncio
> from claude_agent_sdk import query, AssistantMessage, ResultMessage, TextBlock, ToolUseBlock
>
>
> async def main():
>     try:
>         async for message in query(prompt="Summarize this project"):
>             if isinstance(message, AssistantMessage):
>                 # Each AssistantMessage carries one content block
>                 for block in message.content:
>                     if isinstance(block, TextBlock):
>                         print(f"Claude: {block.text}")
>                     elif isinstance(block, ToolUseBlock):
>                         print(f"Tool call: {block.name}")
>             if isinstance(message, ResultMessage):
>                 if message.subtype == "success" and message.is_error:
>                     print(f"Error: {message.result}")
>                 elif message.subtype == "success":
>                     print(message.result)
>                 else:
>                     print(f"Stopped: {message.subtype}")
>     except Exception as error:
>         # A single-shot query() raises after yielding an error result. If the
>         # failure was an error result, the branches above have
>         # already run; connection or process failures yield no result message.
>         print(f"Session ended with an error: {error}")
>
>
> asyncio.run(main())
> ```
>
> ```typescript TypeScript theme={null}
> import { query } from "@anthropic-ai/claude-agent-sdk";
>
> try {
>   for await (const message of query({ prompt: "Summarize this project" })) {
>     if (message.type === "assistant") {
>       // Each assistant message carries one content block
>       for (const block of message.message.content) {
>         if (block.type === "text") {
>           console.log(`Claude: ${block.text}`);
>         } else if (block.type === "tool_use") {
>           console.log(`Tool call: ${block.name}`);
>         }
>       }
>     }
>     if (message.type === "result") {
>       if (message.subtype === "success" && message.is_error) {
>         console.log(`Error: ${message.result}`);
>       } else if (message.subtype === "success") {
>         console.log(message.result);
>       } else {
>         console.log(`Stopped: ${message.subtype}`);
>       }
>     }
>   }
> } catch (error) {
>   // A single-shot query() throws after yielding an error result. If the
>   // failure was an error result, the branches above have
>   // already run; connection or process failures yield no result message.
>   console.log(`Session ended with an error: ${error}`);
> }
> ```

## Tool execution

Tools give your agent the ability to take action. Without tools, Claude can only respond with text. With tools, Claude can read files, run commands, search code, and interact with external services.

### Built-in tools

The SDK includes the same tools that power Claude Code:

| Category | Tools | What they do |
| :- | :- | :- |
| **File operations** | `Read`, `Edit`, `Write` | Read, modify, and create files |
| **Search** | `Glob`, `Grep` | Find files by pattern, search content with regex |
| **Execution** | `Bash` | Run shell commands, scripts, git operations |
| **Web** | `WebSearch`, `WebFetch` | Search the web, fetch and parse pages |
| **Discovery** | `ToolSearch` | Dynamically find and load tools on-demand instead of preloading all of them |
| **Orchestration** | `Agent`, `Skill`, `AskUserQuestion`, `TaskCreate`, `TaskUpdate` | Spawn subagents, invoke skills, ask the user, track tasks |

On the [models that don't get the task-tracking tools](/docs/en/agent-sdk/todo-tracking#model-availability), Claude Code provides `TaskCreate` and `TaskUpdate` only when you opt in.

Beyond built-in tools, you can:

* **Connect external services** with [MCP servers](/docs/en/agent-sdk/mcp) (databases, browsers, APIs)
* **Define custom tools** with [custom tool handlers](/docs/en/agent-sdk/custom-tools)
* **Load project skills** via [setting sources](/docs/en/agent-sdk/claude-code-features) for reusable workflows

### Tool permissions

Claude determines which tools to call based on the task, but you control whether those calls are allowed to execute. Use these options to auto-approve tools, block tools, and set the permission mode:

* **`allowed_tools` / `allowedTools`** auto-approves listed tools. An agent with `["Read", "Glob", "Grep"]` in its allowed tools list runs those tools without prompting, with exceptions such as reads from [network paths](/docs/en/permissions#network-paths). Tools not listed are still available, and calls to them that need approval fall through to the permission mode and `canUseTool`.
* **`disallowed_tools` / `disallowedTools`** blocks listed tools, regardless of other settings. See [Permissions](/docs/en/agent-sdk/permissions) for the order that rules are checked before a tool runs.
* **`permission_mode` / `permissionMode`** controls how much human oversight you want. The SDK evaluates the active mode together with your allow and deny rules in a fixed order, described in [How permissions are evaluated](/docs/en/agent-sdk/permissions#how-permissions-are-evaluated). See [Permission mode](#permission-mode) for available modes.

You can also scope individual tools with rules like `"Bash(npm test)"` to auto-approve specific commands. For other rule patterns, see [Permission rule syntax](/docs/en/permissions#permission-rule-syntax).

When a tool is denied, Claude receives a rejection message and typically attempts a different approach or reports that it couldn't proceed.

### Parallel tool execution

When Claude requests multiple tool calls in a single turn, both SDKs can run them concurrently or sequentially depending on the tool. Read-only tools (like `Read`, `Glob`, `Grep`, and MCP tools marked as read-only) can run concurrently. Tools that modify state (like `Edit`, `Write`, and `Bash`) run sequentially to avoid conflicts.

Custom tools default to sequential execution. To enable parallel execution for a custom tool, set `readOnlyHint` in its annotations. Both the [TypeScript](/docs/en/agent-sdk/typescript#tool) and [Python](/docs/en/agent-sdk/python#tool) SDKs use this field name from the MCP SDK.

## Control how the loop runs

You can limit how many turns the loop takes, how much it costs, how deeply Claude reasons, and whether tools require approval before running. All of these are fields on [`ClaudeAgentOptions`](/docs/en/agent-sdk/python#claudeagentoptions) (Python) / [`Options`](/docs/en/agent-sdk/typescript#options) (TypeScript).

### Turns and budget

| Option | What it controls | Default |
| :- | :- | :- |
| Max turns (`max_turns` / `maxTurns`) | Maximum number of [turns](#turns-and-messages) | No limit |
| Max budget (`max_budget_usd` / `maxBudgetUsd`) | Estimated spend at which the loop stops | No limit |

When a turn reaches either limit, the SDK returns a `ResultMessage` with a corresponding error subtype (`error_max_turns` or `error_max_budget_usd`). See [Handle the result](#handle-the-result) for how to check these subtypes and [`ClaudeAgentOptions`](/docs/en/agent-sdk/python#claudeagentoptions) / [`Options`](/docs/en/agent-sdk/typescript#options) for syntax.

The budget cap covers [subagents](/docs/en/agent-sdk/subagents): their spend counts toward the total. Once spend reaches the cap, spawning another subagent fails with `Budget limit reached`, and Claude Code stops any background subagents still running. The cap-enforcement behaviors require Claude Code v2.1.217 or later.

With [streaming input](/docs/en/agent-sdk/streaming-vs-single-mode), a message that is still queued when a turn ends at the max-turns limit stays queued. Claude Code doesn't add it to that turn's last model call. It starts a new turn for the message, and the max-turns count starts over for that turn. The budget total keeps accumulating across messages, and once spend reaches `maxBudgetUsd`, later messages in the same conversation end with the `error_max_budget_usd` result. A [`/clear`](/docs/en/agent-sdk/cost-tracking) starts the budget over.

#### Budget headroom

Claude Code compares spend with the `max_budget_usd` / `maxBudgetUsd` cap after model responses arrive, because each response's cost comes from the token usage the API returns with it. The response that reaches the cap still completes and counts toward [`total_cost_usd`](/docs/en/agent-sdk/cost-tracking#get-the-total-cost-of-a-query). Spend can therefore pass the cap by up to the cost of that one response, plus anything that subagents still running at that moment spend before they stop. Leave headroom for this when you set the cap.

### Effort level

The `effort` option controls how much reasoning Claude applies. Lower effort levels use fewer tokens per turn and reduce cost. Not all models support the effort parameter. See [Effort](https://platform.claude.com/docs/en/build-with-claude/effort) for which models support it.

| Level | Behavior | Good for |
| :- | :- | :- |
| `"low"` | Minimal reasoning, fast responses | File lookups, listing directories |
| `"medium"` | Balanced reasoning | Routine edits, standard tasks |
| `"high"` | Thorough analysis | Refactors, debugging |
| `"xhigh"` | Extended reasoning depth | Coding and agentic tasks on the [models that support it](/docs/en/model-config#adjust-effort-level) |
| `"max"` | Maximum reasoning depth | Multi-step problems requiring deep analysis |

If you don't set `effort`, Claude Code resolves the effort level itself, in the order [Adjust effort level](/docs/en/model-config#adjust-effort-level) describes.

> [!NOTE]
>
> `effort` trades latency and token cost for reasoning depth within each response. [Extended thinking](https://platform.claude.com/docs/en/build-with-claude/extended-thinking) produces `thinking` blocks in the output, and the `display` field on `ThinkingConfig` for [Python](/docs/en/agent-sdk/python#thinkingconfig) or [TypeScript](/docs/en/agent-sdk/typescript#thinkingconfig) controls whether you receive their text.

Use lower effort for agents doing simple, well-scoped tasks, such as listing files or running a single grep, to reduce cost and latency. Set `effort` in the top-level `query()` options for the [session](/docs/en/sub-agents#choose-an-effort-level), or per subagent with the `effort` field on [`AgentDefinition`](/docs/en/agent-sdk/subagents#agentdefinition-configuration) to override the session level.

### Permission mode

The permission mode option (`permission_mode` in Python, `permissionMode` in TypeScript) controls whether the agent asks for approval before using tools:

| Mode | Behavior | Use case |
| :- | :- | :- |
| `"default"` | Tool calls that need approval and aren't covered by allow rules trigger your `canUseTool` callback; no callback means deny | Interactive applications with a custom approval callback |
| `"acceptEdits"` | Auto-approves file edits and common filesystem commands (`mkdir`, `touch`, `mv`, `cp`, etc.) inside your [working directories](/docs/en/permissions#working-directories); other Bash commands follow default rules | You trust Claude's edits and want faster iteration, such as during prototyping or when working in an isolated directory |
| `"plan"` | Claude explores and plans. Edits made with Claude's file tools go to your `canUseTool` callback even when an allow rule matches them | You want Claude to produce a plan first, such as during code review or before a large change |
| `"dontAsk"` | Denies calls that would show a permission prompt, though a [mod](/docs/en/plugins/mods/overview) you installed can still approve [some of those calls](/docs/en/permissions#precedence-among-rules-hooks-and-mods). [Most calls that match an allow rule](/docs/en/agent-sdk/permissions#calls-an-allow-rule-never-approves) still run | Headless agents with nobody to approve calls |
| `"auto"` | Uses a model classifier to review actions such as shell commands and network requests, allowing or blocking each one it reviews. See [Auto mode](/docs/en/permission-modes#eliminate-prompts-with-auto-mode) for availability and the decision order | Autonomous agents that still want safety guardrails on tool use |
| `"bypassPermissions"` | Runs tool calls without asking for approval, including calls to tools you didn't list in `allowedTools`. A few calls still go to your `canUseTool` callback, listed under [Bypass permissions mode](/docs/en/agent-sdk/permissions#bypass-permissions-mode-bypasspermissions). To avoid a startup failure on Linux and macOS, run the agent as a non-root user. Use only in isolated environments where the agent's actions can't affect systems you care about | CI, containers, or other isolated environments |

For interactive applications, use `"default"` with a tool approval callback to surface approval prompts. For agents that edit files on a dev machine, use `"acceptEdits"`. Reserve `"bypassPermissions"` for CI, containers, or other isolated environments. See [Permissions](/docs/en/agent-sdk/permissions) for full details.

### Model

Set the `model` option to choose which model runs the session. For more information, see [Choose a model](/docs/en/agent-sdk/configuration#choose-a-model).

## The context window

The context window is the total amount of information available to Claude during a session. It does not reset between turns within a session. Everything accumulates: the system prompt, tool definitions, conversation history, tool inputs, and tool outputs. Content that stays the same across turns (system prompt, tool definitions, CLAUDE.md) is automatically [prompt cached](https://platform.claude.com/docs/en/build-with-claude/prompt-caching), which reduces cost and latency for repeated prefixes. For how a custom system prompt or `append` text affects cache reuse across sessions, see [Modifying system prompts](/docs/en/agent-sdk/modifying-system-prompts#improve-prompt-caching-across-users-and-machines).

### What consumes context

Here's how each component affects context in the SDK:

| Source | When it loads | Impact |
| :- | :- | :- |
| **System prompt** | Every request | Small fixed cost, always present |
| **CLAUDE.md files** | Session start, via [`settingSources`](/docs/en/agent-sdk/claude-code-features) | Content in every request (but prompt-cached) |
| **Tool definitions** | Every request for core built-in tools such as Bash, Read, and Edit; on demand for MCP tools and other built-in tools, which [tool search](/docs/en/agent-sdk/mcp#mcp-tool-search) defers by default | Every schema loads upfront in the cases under [Configure tool search](/docs/en/agent-sdk/tool-search#configure-tool-search) |
| **Conversation history** | Accumulates over turns | Grows with each turn: prompts, responses, tool inputs, tool outputs |
| **Skill descriptions** | Session start, via setting sources | Short summaries; full content loads only when invoked |

Large tool outputs consume significant context. Reading a big file or running a command with verbose output can use thousands of tokens in a single turn. Context accumulates across turns, so longer sessions with many tool calls build up significantly more context than short ones.

### Automatic compaction

When the conversation approaches the [auto-compact window](/docs/en/model-config#default-auto-compact-thresholds), the SDK automatically compacts it, summarizing older history to free space and keeping your most recent exchanges and key decisions intact. The SDK emits a message with `type: "system"` and `subtype: "compact_boundary"` in the stream when this happens. In Python this is a `SystemMessage`, and in TypeScript it is a separate `SDKCompactBoundaryMessage` type.

Compaction replaces older messages with a summary, so specific instructions from early in the conversation may not be preserved. Persistent rules belong in CLAUDE.md (loaded via [`settingSources`](/docs/en/agent-sdk/claude-code-features)) rather than in the initial prompt, because CLAUDE.md content is re-injected on every request.

You can customize compaction behavior in several ways:

* **Summarization instructions in CLAUDE.md:** The compactor reads your CLAUDE.md like any other context, so you can include a section telling it what to preserve when summarizing. The compactor matches on intent, so the section header is free-form.
* **`PreCompact` hook:** Run custom logic before compaction occurs, for example to archive the full transcript. The hook receives a `trigger` field (`manual` or `auto`). See [hooks](/docs/en/agent-sdk/hooks).
* **Manual compaction:** Send `/compact` as a prompt string to trigger compaction on demand. Commands sent this way are ordinary SDK inputs. See [dispatch commands by name](/docs/en/agent-sdk/skills#dispatch-commands-by-name).

> [accordion] Example: Summarization instructions in CLAUDE.md
>
> Add a section to your project's CLAUDE.md telling the compactor what to preserve. The header name isn't special; use any clear label.
>
> ```markdown CLAUDE.md theme={null}
> # Summary instructions
>
> When summarizing this conversation, always preserve:
> - The current task objective and acceptance criteria
> - File paths that have been read or modified
> - Test results and error messages
> - Decisions made and the reasoning behind them
> ```

### Keep context efficient

A few strategies for long-running agents:

* **Use subagents for subtasks.** A subagent returns only its final response, so your main agent's context grows by a summary, not by the subtask's transcript.
* **Be selective with tools.** Every tool definition takes context space. Use the `tools` field on [`AgentDefinition`](/docs/en/agent-sdk/subagents#agentdefinition-configuration) to scope subagents to the minimum set they need.
* **Watch MCP server costs.** [MCP tool search](/docs/en/agent-sdk/mcp#mcp-tool-search) defers MCP tool schemas by default and loads them on demand. When tool search is off or has fallen back to upfront loading, each MCP server adds all its tool schemas to every request, so a few servers with many tools can consume significant context before the agent does any work. See [Configure tool search](/docs/en/agent-sdk/tool-search#configure-tool-search) for the configurations where the fallback applies.
* **Use lower effort for routine tasks.** Set [effort](#effort-level) to `"low"` for agents that only need to read files or list directories. This reduces token usage and cost.

For a detailed breakdown of per-feature context costs, see [Understand context costs](/docs/en/features-overview#understand-context-costs).

## Sessions and continuity

Each interaction with the SDK creates or continues a session. Capture the session ID from `ResultMessage.session_id` (available in both SDKs) to resume later. The TypeScript SDK also exposes it as a direct field on the init `SystemMessage`; in Python it's nested in `SystemMessage.data`.

When you resume, the full context from previous turns is restored: files that were read, analysis that was performed, and actions that were taken. You can also fork a session to branch into a different approach without modifying the original.

See [Session management](/docs/en/agent-sdk/sessions) for the full guide on resume, continue, and fork patterns. To resume sessions across stateless containers or serverless hosts, pass a [`session_store` / `sessionStore` adapter](/docs/en/agent-sdk/session-storage) so the SDK mirrors transcripts to your own backend and another host can resume them. The Claude Code subprocess still writes to local disk first. See [Dual-write architecture](/docs/en/agent-sdk/session-storage#dual-write-architecture) for which copy outlives a fresh session versus a run resumed from the store, and how to keep the local copy ephemeral.

> [!NOTE]
>
> In Python, `ClaudeSDKClient` handles session IDs automatically across multiple calls. See the [Python SDK reference](/docs/en/agent-sdk/python#choosing-between-query-and-claudesdkclient) for details.

## Handle the result

When the loop ends, the `ResultMessage` tells you what happened and gives you the output. The `subtype` field (available in both SDKs) is the primary way to check termination state.

| Result subtype | What happened | `result` field available? |
| :- | :- | :-: |
| `success` | The loop ended. Check `is_error` and `stop_reason` to see whether Claude finished the task | Yes |
| `error_max_turns` | Hit the `maxTurns` limit before finishing | No |
| `error_max_budget_usd` | Hit the `maxBudgetUsd` limit before finishing | No |
| `error_during_execution` | An error interrupted the loop (for example, a cancelled request) | No |
| `error_max_structured_output_retries` | No valid structured output was produced within the configured retry limit: every attempt failed validation, or a model fallback retracted the completed output with no successful retry | No |

The `result` field contains the final text output and is only present on the `success` variant. Check the `subtype` and `is_error` fields before you read it. When the loop ends on a failed API request such as a failed sign-in or a rate limit, `is_error` is `true` and the subtype is still `success`. The `result` field then contains the error text, which can be empty.

All result subtypes carry `total_cost_usd`, `usage`, `num_turns`, and `session_id` so you can track cost and resume even after errors. Guard for these cases:

* A session crash can end with no result, or with an `error_during_execution` result whose cost fields may be zeroed and whose `stop_reason` is `null`. See [Recover totals after a session crash](/docs/en/agent-sdk/cost-tracking#recover-totals-after-a-session-crash).
* In Python, `total_cost_usd`, `usage`, and `model_usage` are typed as optional, so check that they aren't `None` before you read them.

The `usage` field covers only the main agent loop. Use `modelUsage`, or `model_usage` in Python, for whole-tree token and cost accounting. See [Tracking costs and usage](/docs/en/agent-sdk/cost-tracking) for details on interpreting the `usage` fields.

> [!NOTE]
>
> When a query ends on an error result:
>
> * A single-shot `query()` call yields the final result message, then raises an error that includes the failure text, such as `Reached maximum number of turns`. The raise is intentional. Wrap the loop in a try block if your code needs to continue past it. The underlying Claude Code process also exits with a nonzero code.
> * A streaming input session stays alive, and you can keep sending messages, except after a session crash.
> * In TypeScript, the loop over `query()` in a streaming input session throws when the last response ends in an error result. Wrap the loop in a try block if your code needs to continue past it.

The result also includes a `stop_reason` field (`string | null` in TypeScript, `str | None` in Python) indicating why the model stopped generating on its final turn. Common values are `end_turn` (model finished normally), `max_tokens` (hit the output token limit), and `refusal` (the model declined the request). On error results that the loop produced, `stop_reason` carries the value from the last assistant response before the loop ended; the result Claude Code synthesizes after a session crash carries `null`.

To detect refusals, check `stop_reason === "refusal"` (TypeScript) or `stop_reason == "refusal"` (Python). See [`SDKResultMessage`](/docs/en/agent-sdk/typescript#sdkresultmessage) (TypeScript) or [`ResultMessage`](/docs/en/agent-sdk/python#resultmessage) (Python) for the full type.

## Hooks

[Hooks](/docs/en/agent-sdk/hooks) are callbacks that fire at specific points in the loop: before a tool runs, after it returns, when the agent finishes, and so on. Some commonly used hooks are:

| Hook | When it fires | Common uses |
| :- | :- | :- |
| `PreToolUse` | Before a tool executes | Validate inputs, block dangerous commands |
| `PostToolUse` | After a tool returns | Audit outputs, trigger side effects |
| `UserPromptSubmit` | When a prompt is sent | Inject additional context into prompts |
| `Stop` | When the agent finishes | Validate the result, save session state |
| `SubagentStart` / `SubagentStop` | When a subagent spawns or completes | Track and aggregate parallel task results |
| `PreCompact` | Before context compaction | Archive full transcript before summarizing |

Hooks run in your application process, not inside the agent's context window, so they don't consume context. Hooks can also short-circuit the loop: a `PreToolUse` hook that rejects a tool call prevents it from executing, and Claude receives the rejection message instead.

Both SDKs support all the events above. The TypeScript SDK includes additional events that Python does not yet support. See [Control execution with hooks](/docs/en/agent-sdk/hooks) for the complete event list, per-SDK availability, and the full callback API.

## Put it all together

This example combines the key concepts from this page into a single agent that fixes failing tests. It configures the agent with allowed tools (auto-approved so the agent runs autonomously), project settings, and safety limits on turns and reasoning effort. As the loop runs, it captures the session ID for potential resumption, handles the final result, and prints the total cost.

Because a single-shot `query()` call raises after yielding an error result, the loop is wrapped in a try block so the script exits cleanly when a limit is hit.

```python Python theme={null}
import asyncio
from claude_agent_sdk import query, ClaudeAgentOptions, ResultMessage


async def run_agent():
    session_id = None

    try:
        async for message in query(
            prompt="Find and fix the bug causing test failures in the auth module",
            options=ClaudeAgentOptions(
                allowed_tools=[
                    "Read",
                    "Edit",
                    "Bash",
                    "Glob",
                    "Grep",
                ],  # Listing tools here auto-approves them (no prompting)
                setting_sources=[
                    "project"
                ],  # Load CLAUDE.md, skills, hooks from current directory
                max_turns=30,  # Prevent runaway sessions
                effort="high",  # Thorough reasoning for complex debugging
            ),
        ):
            # Handle the final result
            if isinstance(message, ResultMessage):
                session_id = message.session_id  # Save for potential resumption

                if message.subtype == "success" and message.is_error:
                    print(f"Error: {message.result}")
                elif message.subtype == "success":
                    print(f"Done: {message.result}")
                elif message.subtype == "error_max_turns":
                    # Agent ran out of turns. Resume with a higher limit.
                    print(f"Hit turn limit. Resume session {session_id} to continue.")
                elif message.subtype == "error_max_budget_usd":
                    print("Hit budget limit.")
                else:
                    print(f"Stopped: {message.subtype}")
                if message.total_cost_usd is not None:
                    print(f"Cost: ${message.total_cost_usd:.4f}")
    except Exception as error:
        # A single-shot query() raises after yielding an error result. If the
        # failure was an error result, the branches above have
        # already run; connection or process failures yield no result message.
        print(f"Session ended with an error: {error}")


asyncio.run(run_agent())
```

```typescript TypeScript theme={null}
import { query } from "@anthropic-ai/claude-agent-sdk";

let sessionId: string | undefined;

try {
  for await (const message of query({
    prompt: "Find and fix the bug causing test failures in the auth module",
    options: {
      allowedTools: ["Read", "Edit", "Bash", "Glob", "Grep"], // Listing tools here auto-approves them (no prompting)
      settingSources: ["project"], // Load CLAUDE.md, skills, hooks from current directory
      maxTurns: 30, // Prevent runaway sessions
      effort: "high" // Thorough reasoning for complex debugging
    }
  })) {
    // Save the session ID to resume later if needed
    if (message.type === "system" && message.subtype === "init") {
      sessionId = message.session_id;
    }

    // Handle the final result
    if (message.type === "result") {
      if (message.subtype === "success" && message.is_error) {
        console.log(`Error: ${message.result}`);
      } else if (message.subtype === "success") {
        console.log(`Done: ${message.result}`);
      } else if (message.subtype === "error_max_turns") {
        // Agent ran out of turns. Resume with a higher limit.
        console.log(`Hit turn limit. Resume session ${sessionId} to continue.`);
      } else if (message.subtype === "error_max_budget_usd") {
        console.log("Hit budget limit.");
      } else {
        console.log(`Stopped: ${message.subtype}`);
      }
      console.log(`Cost: $${message.total_cost_usd.toFixed(4)}`);
    }
  }
} catch (error) {
  // A single-shot query() throws after yielding an error result. If the
  // failure was an error result, the branches above have
  // already run; connection or process failures yield no result message.
  console.log(`Session ended with an error: ${error}`);
}
```

When the agent finishes successfully, the example prints a `Done:` line with the agent's summary of the fix, then a line like `Cost: $0.0312`.

## Next steps

Now that you understand the loop, here's where to go depending on what you're building:

* **Haven't run an agent yet?** Start with the [quickstart](/docs/en/agent-sdk/quickstart) to get the SDK installed and see a full example running end to end.
* **Ready to hook into your project?** [Load CLAUDE.md, skills, and filesystem hooks](/docs/en/agent-sdk/claude-code-features) so the agent follows your project conventions automatically.
* **Building an interactive UI?** Enable [streaming](/docs/en/agent-sdk/streaming-output) to show live text and tool calls as the loop runs.
* **Need tighter control over what the agent can do?** Lock down tool access with [permissions](/docs/en/agent-sdk/permissions), and use [hooks](/docs/en/agent-sdk/hooks) to audit, block, or transform tool calls before they execute.
* **Running long or expensive tasks?** Offload isolated work to [subagents](/docs/en/agent-sdk/subagents) to keep your main context lean.
* **Deploying as a service?** See [Hosting the Agent SDK](/docs/en/agent-sdk/hosting) for container and serverless guidance, and [Session storage](/docs/en/agent-sdk/session-storage) to persist sessions to your own backend.

For the broader conceptual picture of the agentic loop (not SDK-specific), see [How Claude Code works](/docs/en/how-claude-code-works). For a practical guide to designing loops in Claude Code, from turn-based to goal-based and proactive loops, see [Loop engineering: getting started with loops](https://claude.com/blog/getting-started-with-loops) on the blog.