# Use Claude Code features in the SDK
Source: https://code.claude.com/docs/en/agent-sdk/claude-code-features

Load project instructions, skills, hooks, and other Claude Code features into your SDK agents.

The Agent SDK is built on the same foundation as Claude Code, which means your SDK agents have access to the same filesystem-based features: project instructions (`CLAUDE.md` and rules), skills, hooks, and more.

When you omit `settingSources`, `query()` reads the same filesystem settings as the Claude Code CLI: user, project, and local settings, CLAUDE.md files, and `.claude/` skills, agents, and commands. To run without these, pass `settingSources: []`. Inputs such as managed policy settings and the global `~/.claude.json` config are still read. For more information, see [What settingSources does not control](#what-settingsources-does-not-control).

## Control filesystem settings with settingSources

The setting sources option ([`setting_sources`](/docs/en/agent-sdk/python#claudeagentoptions) in Python, [`settingSources`](/docs/en/agent-sdk/typescript#settingsource) in TypeScript) controls which filesystem-based settings the SDK loads. Pass an explicit list to opt in to specific sources, or pass an empty array to disable user, project, and local settings.

This example loads both user-level and project-level settings by setting `settingSources` to `["user", "project"]`:

```python Python theme={null}
from claude_agent_sdk import query, ClaudeAgentOptions, AssistantMessage, ResultMessage
import asyncio


async def main():
    async for message in query(
        prompt="Help me refactor the auth module",
        options=ClaudeAgentOptions(
            # "user" loads from ~/.claude/, "project" loads from ./.claude/ in cwd.
            # Together they give the agent access to CLAUDE.md, skills, hooks, and
            # permissions from both locations.
            setting_sources=["user", "project"],
            allowed_tools=["Read", "Edit", "Bash"],
        ),
    ):
        if isinstance(message, AssistantMessage):
            for block in message.content:
                if hasattr(block, "text"):
                    print(block.text)
        if isinstance(message, ResultMessage) and message.subtype == "success":
            print(f"\nResult: {message.result}")


asyncio.run(main())
```

```typescript TypeScript theme={null}
import { query } from "@anthropic-ai/claude-agent-sdk";

for await (const message of query({
  prompt: "Help me refactor the auth module",
  options: {
    // "user" loads from ~/.claude/, "project" loads from ./.claude/ in cwd.
    // Together they give the agent access to CLAUDE.md, skills, hooks, and
    // permissions from both locations.
    settingSources: ["user", "project"],
    allowedTools: ["Read", "Edit", "Bash"]
  }
})) {
  if (message.type === "assistant") {
    for (const block of message.message.content) {
      if (block.type === "text") console.log(block.text);
    }
  }
  if (message.type === "result" && message.subtype === "success") {
    console.log(`\nResult: ${message.result}`);
  }
}
```

When this runs, the assistant's response prints to stdout, followed by a final result line once the run completes.

Each source loads settings from a specific location, where `<cwd>` is the working directory you pass via the `cwd` option, or the process's current directory if unset. For the full type definition, see [`SettingSource`](/docs/en/agent-sdk/typescript#settingsource) (TypeScript) or [`SettingSource`](/docs/en/agent-sdk/python#settingsource) (Python).

| Source | What it loads | Location |
| :- | :- | :- |
| `"project"` | Project `settings.json` and hooks; project CLAUDE.md and `.claude/rules/*.md`; project skills, commands, and subagents | `<cwd>/.claude/` for `settings.json` and hooks. `<cwd>` and its [parent directories](/docs/en/memory#how-claude-md-files-load) for CLAUDE.md and rules. `<cwd>` and every parent directory up to the repository root for skills, commands, and subagents. Also the `.claude/skills/`, `.claude/commands/`, and `.claude/agents/` folders of each directory you pass through the `additionalDirectories` or `add_dirs` option, which the SDK passes to Claude Code as [`--add-dir`](/docs/en/permissions#additional-directories-grant-file-access-not-configuration) |
| `"user"` | User `settings.json`; user CLAUDE.md and `~/.claude/rules/*.md`; user skills, commands, and subagents | `~/.claude/` for `settings.json`, CLAUDE.md, and rules; `~/.claude/skills/`, `~/.claude/commands/`, and `~/.claude/agents/` for skills, commands, and subagents |
| `"local"` | CLAUDE.local.md, `.claude/settings.local.json` | `<cwd>/.claude/` for `settings.local.json`, which [can also load from the repository's root](/docs/en/settings#where-claude-code-keeps-the-local-file-in-a-git-repository) when `<cwd>` is inside a git repository; `<cwd>` and its parent directories for CLAUDE.local.md |

Omitting `settingSources` is equivalent to `["user", "project", "local"]`.

The `cwd` option determines where the SDK looks for project-level inputs. Project `settings.json` loads from `<cwd>/.claude/` with no parent-directory fallback.

### What settingSources does not control

`settingSources` covers user, project, and local settings. A few inputs are read regardless of its value:

| Input | Behavior | To disable |
| :- | :- | :- |
| Managed policy settings | Endpoint-managed policy, such as an MDM plist, registry policy, or managed settings file, loads from the host. [Server-managed settings](/docs/en/server-managed-settings) are fetched on an [eligible configuration](/docs/en/server-managed-settings#platform-availability) when the session authenticates with a qualifying credential, such as an organization OAuth login, a directly configured API key, or a `user_oauth` [Anthropic profile](/docs/en/authentication#anthropic-profiles-and-federation-credentials) | Endpoint policy: remove the managed settings file, plist, or registry policy from the host. Server-managed settings: an [Owner](/docs/en/server-managed-settings#access-control) in your Claude organization controls them; you can't disable them from the SDK |
| `~/.claude.json` global config | Read with any `settingSources` value. To load the file's MCP servers, include the `"user"` source for user-scope servers and the `"local"` source for local-scope servers | Relocate with `CLAUDE_CONFIG_DIR` in `env` |
| Auto memory at `~/.claude/projects/<project>/memory/` | Loaded into the system prompt at session start. The agent writes new memories there with the standard `Write` and `Edit` tools rather than a dedicated memory tool, so those tools must be enabled for the agent to save memories | Set `autoMemoryEnabled: false` in settings, or `CLAUDE_CODE_DISABLE_AUTO_MEMORY=1` in `env` |
| [claude.ai MCP connectors](/docs/en/mcp#use-mcp-servers-from-claude-ai) | Loaded when the session authenticates with your claude.ai login. Not loaded when `CLAUDE_CODE_OAUTH_TOKEN` holds a token from [`claude setup-token`](/docs/en/authentication#generate-a-long-lived-token). Passing `mcpServers: {}` does not suppress the connectors | Set `strictMcpConfig: true`, [`disableClaudeAiConnectors: true`](/docs/en/mcp#disable-claude-ai-connectors) in settings, or `ENABLE_CLAUDEAI_MCP_SERVERS=false` in `env` |
| [`sandbox.credentials`](/docs/en/settings-reference#sandbox-credentials) `deny` entries and file `mask` entries in `~/.claude/settings.json` | When the [command sandbox](/docs/en/sandboxing) runs, Claude Code applies the `deny` entries and keeps the `credentials.files` `mask` entries as restrictions even when `settingSources` excludes user settings. Claude Code uses these entries only to narrow what sandboxed commands can access | Remove the entries from `~/.claude/settings.json` |

> [!WARNING]
>
> Do not rely on default `query()` options for multi-tenant isolation. Because the inputs above are read regardless of `settingSources`, an SDK process can pick up host-level configuration and per-directory memory. For multi-tenant deployments, run each tenant in its own filesystem and set `settingSources: []` plus `CLAUDE_CODE_DISABLE_AUTO_MEMORY=1` in `env`. [Server-managed settings](/docs/en/server-managed-settings) are fetched when the process authenticates with an organization credential; filesystem isolation does not remove them. See [Secure deployment](/docs/en/agent-sdk/secure-deployment).

## Project instructions (CLAUDE.md and rules)

`CLAUDE.md` files and `.claude/rules/*.md` files give your agent persistent context about your project: coding conventions, build commands, architecture decisions, and instructions. When `settingSources` includes `"project"`, as in the [`settingSources` example](#control-filesystem-settings-with-settingsources), the SDK loads these files into context at session start. The agent then follows your project conventions without you repeating them in every prompt.

### CLAUDE.md load locations

| Level | Location | When loaded |
| :- | :- | :- |
| Project (root) | `<cwd>/CLAUDE.md` or `<cwd>/.claude/CLAUDE.md` | `settingSources` includes `"project"` |
| Project rules | `<cwd>/.claude/rules/*.md` and `.claude/rules/*.md` in parent directories | `settingSources` includes `"project"` |
| Project (parent dirs) | `CLAUDE.md` files in directories above `cwd` | `settingSources` includes `"project"`, loaded at session start |
| Project (child dirs) | `CLAUDE.md` files in subdirectories of `cwd` | `settingSources` includes `"project"`, loaded [on demand](/docs/en/memory#how-claude-md-files-load) |
| Local | `<cwd>/CLAUDE.local.md` and `CLAUDE.local.md` in parent directories | `settingSources` includes `"local"` |
| User | `~/.claude/CLAUDE.md` | `settingSources` includes `"user"` |
| User rules | `~/.claude/rules/*.md` | `settingSources` includes `"user"` |

All levels are additive: if both project and user CLAUDE.md files exist, the agent sees both. There is no hard precedence rule between levels; if instructions conflict, the outcome depends on how Claude interprets them. Write non-conflicting rules, or state precedence explicitly in the more specific file ("These project instructions override any conflicting user-level defaults").

> [!TIP]
>
> You can also inject context directly via `systemPrompt` without using CLAUDE.md files. See [Modify system prompts](/docs/en/agent-sdk/modifying-system-prompts). Use CLAUDE.md when you want the same context shared between interactive Claude Code sessions and your SDK agents.

For how to structure and organize CLAUDE.md content, see [Manage Claude's memory](/docs/en/memory).

## Skills

Skills are markdown files that give your agent specialized knowledge and invocable workflows. Unlike `CLAUDE.md` (which loads every session), skills load on demand. The agent receives skill descriptions at startup and loads the full content when relevant.

Skills are discovered from the filesystem through `settingSources`. When the `skills` option on `query()` is omitted, discovered user and project skills are enabled and the Skill tool is available, matching CLI behavior. To control which skills the main agent can invoke, pass `skills` as `"all"`, a list of skill names, or `[]` to disable all. If you also pass a `tools` list, include `"Skill"` so Claude can invoke skills.

```python Python theme={null}
from claude_agent_sdk import query, ClaudeAgentOptions, ResultMessage
import asyncio


# Skills in .claude/skills/ are discovered automatically
# when settingSources includes "project"
async def main():
    async for message in query(
        prompt="Review this PR using our code review checklist",
        options=ClaudeAgentOptions(
            setting_sources=["user", "project"],
            skills="all",
            allowed_tools=["Read", "Grep", "Glob"],
        ),
    ):
        if isinstance(message, ResultMessage) and message.subtype == "success":
            print(message.result)


asyncio.run(main())
```

```typescript TypeScript theme={null}
import { query } from "@anthropic-ai/claude-agent-sdk";

// Skills in .claude/skills/ are discovered automatically
// when settingSources includes "project"
for await (const message of query({
  prompt: "Review this PR using our code review checklist",
  options: {
    settingSources: ["user", "project"],
    skills: "all",
    allowedTools: ["Read", "Grep", "Glob"]
  }
})) {
  if (message.type === "result" && message.subtype === "success") {
    console.log(message.result);
  }
}
```

> [!NOTE]
>
> Skills must be created as filesystem artifacts (`.claude/skills/<name>/SKILL.md`). The SDK does not have a programmatic API for registering skills. See [Agent Skills in the SDK](/docs/en/agent-sdk/skills) for full details.

## Hooks

The SDK supports two ways to define hooks, and they run side by side:

* **Filesystem hooks:** shell commands defined in `settings.json`, loaded when `settingSources` includes the relevant source. These are the same hooks you'd configure for [interactive Claude Code sessions](/docs/en/hooks-guide).
* **Programmatic hooks:** callback functions passed directly to `query()`. These run in your application process and can return structured decisions. See [Control execution with hooks](/docs/en/agent-sdk/hooks).

This example adds a programmatic `PreToolUse` hook that checks each Bash command before it runs. The hook denies commands that contain `rm -rf` and gives Claude the reason. Other commands go through the normal [permission flow](/docs/en/agent-sdk/permissions#how-permissions-are-evaluated):

```python Python theme={null}
from claude_agent_sdk import query, ClaudeAgentOptions, HookMatcher, ResultMessage
import asyncio


# PreToolUse hook callback. Positional args:
#   input_data: HookInput dict with tool_name, tool_input, hook_event_name
#   tool_use_id: str | None, the ID of the tool call being intercepted
#   context: HookContext, reserved for future abort-signal support
async def audit_bash(input_data, tool_use_id, context):
    command = input_data.get("tool_input", {}).get("command", "")
    if "rm -rf" in command:
        return {
            "hookSpecificOutput": {
                "hookEventName": "PreToolUse",
                "permissionDecision": "deny",
                "permissionDecisionReason": "Destructive command blocked",
            }
        }
    return {}  # Empty dict: no decision, normal permissions apply


# Filesystem hooks from .claude/settings.json run automatically
# when settingSources loads them. You can also add programmatic hooks:
async def main():
    async for message in query(
        prompt="Refactor the auth module",
        options=ClaudeAgentOptions(
            setting_sources=["project"],  # Loads hooks from .claude/settings.json
            hooks={
                "PreToolUse": [
                    HookMatcher(matcher="Bash", hooks=[audit_bash]),
                ]
            },
        ),
    ):
        if isinstance(message, ResultMessage) and message.subtype == "success":
            print(message.result)


asyncio.run(main())
```

```typescript TypeScript theme={null}
import { query, type HookInput, type HookJSONOutput } from "@anthropic-ai/claude-agent-sdk";

// PreToolUse hook callback. HookInput is a discriminated union on
// hook_event_name, so narrowing on it gives TypeScript the right
// tool_input shape for this event.
const auditBash = async (input: HookInput): Promise<HookJSONOutput> => {
  if (input.hook_event_name !== "PreToolUse") return {};
  const toolInput = input.tool_input as { command?: string };
  if (toolInput.command?.includes("rm -rf")) {
    return {
      hookSpecificOutput: {
        hookEventName: "PreToolUse",
        permissionDecision: "deny",
        permissionDecisionReason: "Destructive command blocked",
      },
    };
  }
  return {}; // Empty object: no decision, normal permissions apply
};

// Filesystem hooks from .claude/settings.json run automatically
// when settingSources loads them. You can also add programmatic hooks:
for await (const message of query({
  prompt: "Refactor the auth module",
  options: {
    settingSources: ["project"], // Loads hooks from .claude/settings.json
    hooks: {
      PreToolUse: [{ matcher: "Bash", hooks: [auditBash] }]
    }
  }
})) {
  if (message.type === "result" && message.subtype === "success") {
    console.log(message.result);
  }
}
```

### When to use which hook type

| Hook type | Best for |
| :- | :- |
| **Filesystem** (`settings.json`) | Sharing hooks between CLI and SDK sessions. Supports `"command"` (shell scripts), `"http"` (POST to an endpoint), `"mcp_tool"` (call a connected MCP server's tool), `"prompt"` (LLM evaluates a prompt), and `"agent"` (spawns a verifier agent). These fire in the main agent and any subagents it spawns. |
| **Programmatic** (callbacks in `query()`) | Application-specific logic, structured decisions, and in-process integration. These also fire inside subagents. The hook input, the callback's first argument, carries `agent_id` and `agent_type` fields that identify which agent fired the hook. |

> [!NOTE]
>
> The TypeScript SDK supports additional hook events beyond Python, including `SessionStart`, `SessionEnd`, `TeammateIdle`, and `TaskCompleted`. See the [hooks guide](/docs/en/agent-sdk/hooks) for the full event compatibility table.

For full details on programmatic hooks, see [Control execution with hooks](/docs/en/agent-sdk/hooks). For filesystem hook syntax, see [Hooks](/docs/en/hooks).

## Choose the right feature

The Agent SDK gives you access to several ways to extend your agent's behavior. If you're unsure which to use, this table maps common goals to the right approach.

| What you want to do | Use | SDK surface |
| :- | :- | :- |
| Set project conventions your agent always follows | [CLAUDE.md](/docs/en/memory) | `settingSources: ["project"]` loads it automatically |
| Give the agent reference material it loads when relevant | [Skills](/docs/en/agent-sdk/skills) | `settingSources` + `skills` option |
| Run a reusable workflow (deploy, review, release) | [User-invocable skills](/docs/en/agent-sdk/skills) | `settingSources` + `skills` option |
| Delegate an isolated subtask to a fresh context (research, review) | [Subagents](/docs/en/agent-sdk/subagents) | `agents` parameter + `allowedTools: ["Agent"]` |
| Coordinate multiple Claude Code instances with shared task lists and direct inter-agent messaging | [Agent teams](/docs/en/agent-teams) | Not directly configured via SDK options. Agent teams are a CLI feature where one session acts as the team lead, coordinating work across independent teammates |
| Run deterministic logic on tool calls (audit, block, transform) | [Hooks](/docs/en/agent-sdk/hooks) | `hooks` parameter with callbacks, or shell scripts loaded via `settingSources` |
| Give Claude structured tool access to an external service | [MCP](/docs/en/agent-sdk/mcp) | `mcpServers` parameter |

Every feature you enable adds to your agent's context window. For per-feature costs and how these features layer together, see [Extend Claude Code](/docs/en/features-overview#understand-context-costs).

## Related resources

* [Extend Claude Code](/docs/en/features-overview): Conceptual overview of all extension features, with comparison tables and context cost analysis
* [Skills in the SDK](/docs/en/agent-sdk/skills): Full guide to using skills programmatically
* [Subagents](/docs/en/agent-sdk/subagents): Define and invoke subagents for isolated subtasks
* [Hooks](/docs/en/agent-sdk/hooks): Intercept and control agent behavior at key execution points
* [Permissions](/docs/en/agent-sdk/permissions): Control tool access with modes, rules, and callbacks
* [System prompts](/docs/en/agent-sdk/modifying-system-prompts): Inject context without CLAUDE.md files