# Configure your agent
Source: https://code.claude.com/docs/en/agent-sdk/configuration

Configure Agent SDK sessions: compose the options object, set the model, environment, and limits, and find each feature option's page.

An Agent SDK session reads configuration from settings files, environment variables, and the `options` object you pass when you start it. This page shows how to compose the `options` object and what settings files and environment variables control.

For every option's type and default, see the [`Options`](/docs/en/agent-sdk/typescript#options) (TypeScript) and [`ClaudeAgentOptions`](/docs/en/agent-sdk/python#claudeagentoptions) (Python) references.

## Pass options to a session

To configure a session, pass `query()` an options object: `Options` in TypeScript or `ClaudeAgentOptions` in Python. Each field is optional.

This example summarizes a project's open TODOs. It sets these options, shown as TypeScript / Python:

* **`model`**: picks the model
* **`allowedTools` / `allowed_tools`**: pre-approves the listed tools. Tools outside the list stay available. See [Allow and deny rules](/docs/en/agent-sdk/permissions#allow-and-deny-rules).
* **`maxTurns` / `max_turns`**: caps the turn count
* **`cwd`**: sets the working directory

```typescript TypeScript theme={null}
import { query } from "@anthropic-ai/claude-agent-sdk";

for await (const message of query({
  prompt: "Summarize the open TODOs in this repo",
  options: {
    model: "claude-sonnet-5",
    allowedTools: ["Read", "Glob", "Grep"],
    maxTurns: 8,
    cwd: "/path/to/repo",
  },
})) {
  if (message.type === "result" && message.subtype === "success" && !message.is_error) {
    console.log(message.result);
  }
}
```

```python Python theme={null}
import asyncio

from claude_agent_sdk import ClaudeAgentOptions, ResultMessage, query

async def main():
    options = ClaudeAgentOptions(
        model="claude-sonnet-5",
        allowed_tools=["Read", "Glob", "Grep"],
        max_turns=8,
        cwd="/path/to/repo",
    )

    async for message in query(
        prompt="Summarize the open TODOs in this repo",
        options=options,
    ):
        if isinstance(message, ResultMessage) and not message.is_error:
            print(message.result)

asyncio.run(main())
```

Point `cwd` at one of your own projects and run the example. The summary of that project's open TODOs prints when the result message arrives.

## Load settings files

[Settings files](/docs/en/settings#settings-files-and-who-they-affect) such as `.claude/settings.json` hold permission rules, hooks, and other Claude Code configuration. With default options, your agent loads the same user, project, and local settings files as the Claude Code CLI.

To keep personal or project settings out of your agent, list the sources you want in `settingSources` (TypeScript) or `setting_sources` (Python). The same list controls which CLAUDE.md files load. Pass `[]` to skip all three sources.

This example loads the project's shared settings and skips user and local settings:

```typescript TypeScript theme={null}
const options = {
  settingSources: ["project" as const],
};
```

```python Python theme={null}
options = ClaudeAgentOptions(
    setting_sources=["project"],
)
```

For what each source covers and which inputs load independently of the list, such as managed policy, see [Use Claude Code features in the SDK](/docs/en/agent-sdk/claude-code-features).

To add settings for one session, pass a settings file path or an inline JSON string in the `settings` option. TypeScript also accepts a settings object. For how your values combine with settings files, see the precedence order for [TypeScript](/docs/en/agent-sdk/typescript#settings-precedence) and [Python](/docs/en/agent-sdk/python#settings-precedence).

## Choose a model

Unless the `model` option, your settings, or your environment selects a model, a new session starts on [Claude Code's default model](/docs/en/model-config#default-model-setting). For the order of those sources, see [Setting your model](/docs/en/model-config#setting-your-model). Set `model` to pin a specific model, or to pick a smaller one for faster, cheaper agents. The value takes a model alias or a full model name; aliases and the versions they resolve to are listed under [Model aliases](/docs/en/model-config#model-aliases).

Set `fallbackModel` (TypeScript) or `fallback_model` (Python) to name a backup model. When the primary is overloaded or unavailable, the session switches to the backup. The primary is retried at the start of each user turn, so the session returns to it once the outage passes.

In either language, the option accepts a single model or a comma-separated list of backups. For the order and the chain cap, see [Fallback model chains](/docs/en/model-config#fallback-model-chains). In TypeScript, a fallback equal to `model` throws an error at startup.

The examples below show a fallback list in TypeScript and a single fallback in Python:

```typescript TypeScript theme={null}
const options = {
  model: "claude-fable-5",
  fallbackModel: "claude-opus-5,claude-sonnet-5",
};
```

```python Python theme={null}
options = ClaudeAgentOptions(
    model="claude-fable-5",
    fallback_model="claude-opus-5",
)
```

> [!NOTE]
>
> The [Messages API](https://platform.claude.com/docs/en/api/messages) request parameters `temperature`, `top_p`, and `max_tokens` have no fields on the options object in either language. Set the [effort level](/docs/en/agent-sdk/agent-loop#effort-level) or a [spend cap](#limit-turns-and-spend) instead, or call the Messages API when you need those parameters directly.

## Set environment variables

The `env` option sets environment variables for the Claude Code process that runs your session. Whether your values replace the inherited environment or merge over it differs by language:

* **TypeScript**: `env` replaces the subprocess environment
* **Python**: the SDK merges your values over the inherited environment, and your values override the inherited ones

In TypeScript, spread `process.env` into `env` to keep inherited variables such as `PATH`, `HOME`, and `ANTHROPIC_API_KEY`. When you leave `env` unset, the subprocess inherits your environment in both languages.

The example routes API traffic through a gateway by setting `ANTHROPIC_BASE_URL`.

```typescript TypeScript theme={null}
const options = {
  env: { ...process.env, ANTHROPIC_BASE_URL: "https://gateway.example.com" },
};
```

```python Python theme={null}
options = ClaudeAgentOptions(
    env={"ANTHROPIC_BASE_URL": "https://gateway.example.com"},
)
```

The variables you pass can also configure Claude Code itself. For the variables the Claude Code process reads, see [Environment variables](/docs/en/env-vars). To tune API timeouts and stall detection this way, follow the Handle slow or stalled API responses section in the [TypeScript reference](/docs/en/agent-sdk/typescript#handle-slow-or-stalled-api-responses) or the [Python reference](/docs/en/agent-sdk/python#handle-slow-or-stalled-api-responses).

## Set the working directory

Set `cwd` to choose where the session runs. The default is your process's working directory. To run in a different directory, start another session with that `cwd`.

Claude Code reads the working directory to determine:

* **Project settings and hooks**: which project's [settings and hooks load](/docs/en/agent-sdk/claude-code-features#control-filesystem-settings-with-settingsources)
* **Skills**: where [session skills are discovered](/docs/en/agent-sdk/skills)
* **Session storage**: which project a [stored session belongs to](/docs/en/agent-sdk/session-storage#the-sessionstore-interface)

To let tools reach files outside the working directory, add paths with `additionalDirectories` (TypeScript) or `add_dirs` (Python). For the scope of that grant, see [Additional directories grant file access, not configuration](/docs/en/permissions#additional-directories-grant-file-access-not-configuration).

## Limit turns and spend

Cap turns and spend with `maxTurns` / `max_turns` and `maxBudgetUsd` / `max_budget_usd`. Both caps are off when unset. When a turn reaches a cap, the run ends with a result message. The result's subtype is `error_max_turns` for the turn cap and `error_max_budget_usd` for the spend cap. Single-shot and streaming input handle a cap result differently:

* **Single-shot `query()`**: the SDK yields the cap result and then raises, so wrap the loop in a try block to continue past the error
* **Streaming input**: the session stays alive past a cap result, and the max-turns count starts over. The budget total accumulates across messages, and once spend reaches the cap, later messages in the same conversation end with the same budget result. A [`/clear`](/docs/en/agent-sdk/cost-tracking) starts the budget over.
* **Streaming input in TypeScript**: the loop throws when the last response ends in an error result, such as `error_max_turns`. Wrap the loop in a try block to continue past it.

The two caps treat `0` differently:

* **`maxTurns` / `max_turns`**: `0` runs the session without a turn limit, the same as leaving the option unset
* **`maxBudgetUsd` / `max_budget_usd`**: the CLI rejects `0` as an invalid amount at startup, and the session never runs

For more information about both caps, including subagent spend, see [Turns and budget](/docs/en/agent-sdk/agent-loop#turns-and-budget).

## Change configuration mid-session

When you start a session with [streaming input](/docs/en/agent-sdk/streaming-vs-single-mode), you can switch its model and permission mode while it runs. Where you call the setters differs by language:

* **TypeScript**: methods on the object `query()` returns
* **Python**: methods on [`ClaudeSDKClient`](/docs/en/agent-sdk/python#claudesdkclient), since `query()` returns a plain iterator without control methods

Both languages have the same setters:

* **`setModel()` / `set_model()`**: switches the model. Omit the argument to use [Claude Code's default model](/docs/en/model-config#default-model-setting) rather than the one you passed in options. If auto mode doesn't support the new model, a session in auto mode [changes to `default` mode](/docs/en/agent-sdk/permissions#auto-mode-auto).
* **`setPermissionMode()` / `set_permission_mode()`**: switches the permission mode

TypeScript also has `applyFlagSettings()` and `updateSettings()`:

* **`applyFlagSettings()`**: applies settings at runtime, as in `await session.applyFlagSettings({ effortLevel: "high" })`. The method takes settings file keys rather than options fields, so check the [`applyFlagSettings()` reference](/docs/en/agent-sdk/typescript#applyflagsettings) for the schema and for which keys take effect mid-session.
* **`updateSettings()`**: writes one allowlisted key to a settings file, as in `await session.updateSettings("localSettings", { outputStyle: "Explanatory" })`. That output style persists for the project's later sessions that load `local` settings. The [`updateSettings()` reference](/docs/en/agent-sdk/typescript#updatesettings) names the key each settings source accepts, when it takes effect, and version requirements.

The example below runs a two-turn session, changes the configuration between the turns, and prints the model that answered each turn. In TypeScript, the prompt stream holds the second message until the setters have run, and the second turn runs on the new model.

```typescript TypeScript theme={null}
import { query, type SDKUserMessage } from "@anthropic-ai/claude-agent-sdk";

function userMessage(text: string): SDKUserMessage {
  return { type: "user", message: { role: "user", content: text }, parent_tool_use_id: null };
}

// Hold the second prompt until the setters have run.
let startSecondTurn!: () => void;
const secondTurnReady = new Promise<void>((resolve) => {
  startSecondTurn = resolve;
});

async function* turnPrompts(): AsyncGenerator<SDKUserMessage, void> {
  yield userMessage("Reply with exactly: ready");
  await secondTurnReady;
  yield userMessage("Reply with exactly: done");
}

const session = query({
  prompt: turnPrompts(),
  options: {
    model: "claude-sonnet-5",
  },
});

let turnModel = "";
let completedTurns = 0;

for await (const message of session) {
  if (message.type === "assistant") {
    turnModel = message.message.model;
  } else if (message.type === "result") {
    completedTurns += 1;
    if (completedTurns === 1) {
      console.log(`First turn model: ${turnModel}`);
      await session.setModel("claude-opus-5");
      await session.setPermissionMode("acceptEdits");
      startSecondTurn();
    } else {
      console.log(`Second turn model: ${turnModel}`);
      break;
    }
  }
}
```

```python Python theme={null}
import asyncio

from claude_agent_sdk import AssistantMessage, ClaudeAgentOptions, ClaudeSDKClient

async def main():
    options = ClaudeAgentOptions(model="claude-sonnet-5")

    async with ClaudeSDKClient(options=options) as client:
        await client.query("Reply with exactly: ready")
        first_model = ""
        async for message in client.receive_response():
            if isinstance(message, AssistantMessage):
                first_model = message.model

        await client.set_model("claude-opus-5")
        await client.set_permission_mode("acceptEdits")

        await client.query("Reply with exactly: done")
        second_model = ""
        async for message in client.receive_response():
            if isinstance(message, AssistantMessage):
                second_model = message.model

    print(f"First turn model: {first_model}")
    print(f"Second turn model: {second_model}")

asyncio.run(main())
```

On the Claude API, the program prints `First turn model: claude-sonnet-5`, then `Second turn model: claude-opus-5` after the switch.

> [!NOTE]
>
> Each model has its own prompt cache, so after a mid-session switch the next request recomputes the full conversation uncached at the new model's rates. For more information, see [Switching models](/docs/en/prompt-caching#switching-models).

## Configure specific features

The table below maps each option to the feature it configures. For options this page doesn't cover, see the [TypeScript](/docs/en/agent-sdk/typescript#options) and [Python](/docs/en/agent-sdk/python#claudeagentoptions) references. If you know your goal but not which option serves it, start from [Choose the right feature](/docs/en/agent-sdk/claude-code-features#choose-the-right-feature).

| TypeScript | Python | Controls | Covered in |
| - | - | - | - |
| `permissionMode` | `permission_mode` | What the agent can do without approval | [Configure permissions](/docs/en/agent-sdk/permissions) |
| `allowedTools` | `allowed_tools` | Which tool calls are pre-approved | [Configure permissions](/docs/en/agent-sdk/permissions) |
| `canUseTool` | `can_use_tool` | Your approval callback for tool calls | [Handle tool approval requests](/docs/en/agent-sdk/user-input#handle-tool-approval-requests) |
| `systemPrompt` | `system_prompt` | The agent's instructions | [Modifying system prompts](/docs/en/agent-sdk/modifying-system-prompts) |
| `settingSources` | `setting_sources` | Which filesystem settings load | [Use Claude Code features in the SDK](/docs/en/agent-sdk/claude-code-features) |
| `mcpServers` | `mcp_servers` | External tool servers | [Connect to external tools with MCP](/docs/en/agent-sdk/mcp) |
| `agents` | `agents` | Subagent definitions | [Subagents](/docs/en/agent-sdk/subagents) |
| `hooks` | `hooks` | Callbacks at lifecycle points | [Hooks](/docs/en/agent-sdk/hooks) |
| `skills` | `skills` | Which skills load | [Extend agents with skills](/docs/en/agent-sdk/skills) |
| `plugins` | `plugins` | Which plugins load | [Plugins](/docs/en/agent-sdk/plugins) |
| `outputFormat` | `output_format` | Structured output schemas | [Structured outputs](/docs/en/agent-sdk/structured-outputs) |
| `resume` | `resume` | Continuing a stored session | [Sessions](/docs/en/agent-sdk/sessions) |
| `forkSession` | `fork_session` | Branching a session | [Sessions](/docs/en/agent-sdk/sessions) |
| `sessionStore` | `session_store` | External session persistence | [Session storage](/docs/en/agent-sdk/session-storage) |
| `enableFileCheckpointing` | `enable_file_checkpointing` | Rewindable file edits | [File checkpointing](/docs/en/agent-sdk/file-checkpointing) |
| `effort` | `effort` | How much work Claude puts into responses | [Effort level](/docs/en/agent-sdk/agent-loop#effort-level) |
| `sandbox` | `sandbox` | Sandbox behavior for tool execution | [TypeScript](/docs/en/agent-sdk/typescript#sandbox-configuration) and [Python](/docs/en/agent-sdk/python#sandbox-configuration) references, with deployment context in [Secure deployment](/docs/en/agent-sdk/secure-deployment) |

## Next steps

To see configuration composed into working agents:

* **[Quickstart](/docs/en/agent-sdk/quickstart)**: build and run a first agent end to end
* **[Examples](/docs/en/agent-sdk/examples)**: find a complete, runnable project or a guided Claude Cookbook recipe that matches what you want to build
* **[Multi-tenant isolation](/docs/en/agent-sdk/hosting#multi-tenant-isolation)**: isolate each tenant's settings and memory with `settingSources` / `setting_sources`, `env`, and `cwd`