# Track cost and usage
Source: https://code.claude.com/docs/en/agent-sdk/cost-tracking

Learn how to track token usage, estimate costs, and configure prompt caching with the Claude Agent SDK.

The Claude Agent SDK provides detailed token usage information for each interaction with Claude. This guide explains how to properly track usage and understand cost reporting, especially when dealing with parallel tool uses and multi-step conversations.

For complete API documentation, see the [TypeScript SDK reference](/docs/en/agent-sdk/typescript) and [Python SDK reference](/docs/en/agent-sdk/python).

> [!WARNING]
>
> The `total_cost_usd` and `costUSD` fields are client-side estimates, not authoritative billing data. The SDK computes them locally from a price table bundled at build time, unless a [`modelPricing`](/docs/en/settings-reference#modelpricing) table is in effect. They can drift from what you are actually billed when:
>
> * pricing changes
> * the installed SDK version does not recognize a model
> * billing rules apply that the client cannot model
>
> One billing rule the SDK does model is [data residency pricing](https://platform.claude.com/docs/en/about-claude/pricing#data-residency-pricing). When a response's `usage` reports `inference_geo: "us"`, the SDK multiplies the list price of that response's tokens by 1.1. Per-request fees such as web search aren't multiplied. Requires TypeScript Agent SDK v0.3.239 or later, or Python Agent SDK v0.2.144 or later.
>
> Use these fields for development insight and approximate budgeting. For authoritative billing, see [Manage costs for your organization](/docs/en/costs#manage-costs-for-your-organization). Don't bill end users or trigger financial decisions from these fields.

## Understand token usage

The TypeScript and Python SDKs expose the same usage data with different field names:

* **TypeScript** provides per-step token breakdowns on each assistant message (`message.message.id`, `message.message.usage`), per-model cost via `modelUsage` on the result message, and a cumulative total on the result message.
* **Python** provides per-step token breakdowns on each assistant message as `message.usage` and `message.message_id`, per-model cost via `model_usage` on the result message, and the cumulative total on the result message as `total_cost_usd`.

Both SDKs use the same underlying cost model and expose the same granularity. The difference is in field naming and where per-step usage is nested.

Cost tracking depends on understanding how the SDK scopes usage data:

* **`query()` call:** one invocation of the SDK's `query()` function. A single call can involve multiple steps: Claude responds, uses tools, gets results, and responds again. Each call produces one [`result`](/docs/en/agent-sdk/typescript#sdkresultmessage) message at the end, or more than one in these cases:
  * In [streaming input mode](/docs/en/agent-sdk/streaming-vs-single-mode), one `query()` call carries multiple user turns and each turn emits its own `result` message.
  * In single message input mode, background work still running after the final turn, such as a background command or a [subagent](/docs/en/agent-sdk/subagents), can add a further `result` message.
* **Step:** a single request/response cycle within a `query()` call. Each step produces assistant messages with token usage.
* **Session:** a series of `query()` calls linked by a session ID through the `resume` option. A resumed call's results report the session's whole spend, not just that call's own. See [Accumulate costs across multiple calls](#accumulate-costs-across-multiple-calls) for how the totals carry over.

The following diagram shows the message stream from a single `query()` call, with token usage reported at each step and the cumulative estimate at the end:

![Diagram showing a query producing two steps of messages. Step 1 has four assistant messages sharing the same ID and usage (count once), Step 2 has one assistant message with a new ID, and the final result message shows the estimated total_cost_usd.](https://mintcdn.com/claude-code/gL7ZNMqlDOLl_1GR/images/agent-sdk/message-usage-flow.svg?fit=max\&auto=format\&n=gL7ZNMqlDOLl_1GR\&q=85\&s=e2f05de043872c7b2392ccb4992cf090)

**1. Each step produces assistant messages**

When Claude responds, it sends one or more assistant messages. In TypeScript, each assistant message contains a nested `BetaMessage` (accessed via `message.message`) with an `id` and a [`usage`](https://platform.claude.com/docs/en/api/messages) object with token counts (`input_tokens`, `output_tokens`). In Python, the `AssistantMessage` dataclass exposes the same data directly via `message.usage` and `message.message_id`. When Claude uses multiple tools in one turn, all messages in that turn share the same ID, so deduplicate by ID to avoid double-counting.

**2. The result message provides the cumulative estimate**

The agent loop ends with a result message, typed as [`SDKResultMessage`](/docs/en/agent-sdk/typescript#sdkresultmessage) in TypeScript and [`ResultMessage`](/docs/en/agent-sdk/python#resultmessage) in Python, that includes `total_cost_usd`. If you only need the estimated total, you can ignore the per-step usage and read the last nonzero `total_cost_usd` value.

If you make multiple independent `query()` calls, each result reflects only the cost of that individual call. A call that resumes a session also counts the session's earlier spend.

In streaming input mode, each turn emits its own result message. See [Track costs in streaming input mode](#track-costs-in-streaming-input-mode) for how to read call totals in that mode.

## Track costs in streaming input mode

In [streaming input mode](/docs/en/agent-sdk/streaming-vs-single-mode), one `query()` call carries multiple user turns and each turn emits its own result message. The result fields differ in scope:

* **`usage`**: covers only that turn, and within it only the main agent loop, not any subagents it ran.
* **`total_cost_usd` and `modelUsage`, or `model_usage` in Python**: carry the running total for the whole call so far, plus any spend restored when the call resumed a session.

In a call where your app never sends `/clear`, `/reset`, or `/new`, read the latest result for call totals rather than summing across results.

The running totals start over each time your app sends one of those three commands, and inside a `query()` call nothing else resets them. Three results matter for your accounting:

* **The `/clear` turn's own result**: covers only what has run since the reset, and carries a new `session_id`.
* **Every later result**: keeps counting from that reset.
* **The last result before each `/clear`**: holds the total for the turns since the previous reset.

To total the whole call, add the last result from before each `/clear` to the call's final result. Every other result, including the `/clear` turn's own, is superseded by a later one.

In TypeScript, the SDK also emits an [`SDKConversationResetMessage`](/docs/en/agent-sdk/typescript#sdkconversationresetmessage) at each reset, so you can detect resets from the stream. In Python, the SDK likewise emits a `ConversationResetMessage`. Before Python SDK v0.2.137, the Python iterator dropped that message, so on those versions count the resets yourself from the `/clear` turns your app sends.

`maxBudgetUsd` (TypeScript) or `max_budget_usd` (Python) counts only the call's own spend: totals restored from a resumed session don't count against it, and a `/clear` starts the budget over.

## Get the total cost of a query

The result message, typed as [`SDKResultMessage`](/docs/en/agent-sdk/typescript#sdkresultmessage) in TypeScript and [`ResultMessage`](/docs/en/agent-sdk/python#resultmessage) in Python, includes `total_cost_usd`, the estimated cost of all the `query()` call's steps so far. A call that resumes a session also counts the session's earlier spend. These caveats apply when you read the value:

* A call can yield [more than one result](#understand-token-usage), each with the call's running total, so read the last nonzero value.
* In Python the field is typed as optional, so check that it isn't `None` before you read it.
* Success and error results both carry it, though the final result of a [session crash](#recover-totals-after-a-session-crash) may carry it zeroed.

In streaming input mode, read call totals as described in [Track costs in streaming input mode](#track-costs-in-streaming-input-mode).

The three result-level fields differ in what they count when the agent spawns [subagents](/docs/en/agent-sdk/subagents). Use `modelUsage`, or `model_usage` in Python, for whole-tree token accounting; the `usage` field undercounts as soon as nesting occurs.

| Field | Subagent activity |
| - | - |
| `usage` | Excluded. Counts only the top-level agent loop, so tokens consumed inside subagents are not added |
| `total_cost_usd` | Included. Counts subagent requests alongside the top-level loop |
| `modelUsage` / `model_usage` | Included. Counts subagent requests alongside the top-level loop, broken down by model |

In [single message input mode](/docs/en/agent-sdk/streaming-vs-single-mode#choose-single-shot-or-streaming-input), Claude Code waits for background subagents still running at the end of the final turn.

What the last `result` message includes depends on how that wait ends:

* **The subagents finish**: `total_cost_usd`, `duration_api_ms`, and `modelUsage`, or `model_usage` in Python, include their work.
* **Claude Code stops them first, for example at the [wait cap](/docs/en/headless#background-tasks-at-exit)**: the same fields can omit what they spent after the final turn.

The following examples iterate over the message stream from a `query()` call in single message input mode and print the running cost total each time a `result` message arrives:

```typescript TypeScript theme={null}
import { query } from "@anthropic-ai/claude-agent-sdk";

try {
  for await (const message of query({ prompt: "Summarize this project" })) {
    if (message.type === "result") {
      console.log(`Running total: $${message.total_cost_usd}`);
    }
  }
} catch (error) {
  // A single-shot query() throws after yielding an error result. If the
  // failure was an error result, it still carried total_cost_usd and the
  // branch above has already run; connection or process failures yield
  // no result message.
  console.error(`Session ended with an error: ${error}`);
}
```

```python Python theme={null}
from claude_agent_sdk import query, ResultMessage
import asyncio


async def main():
    try:
        async for message in query(prompt="Summarize this project"):
            if isinstance(message, ResultMessage):
                print(f"Running total: ${message.total_cost_usd or 0}")
    except Exception as error:
        # A single-shot query() raises after yielding an error result. If the
        # failure was an error result, the branch above has already run;
        # connection or process failures yield no result message.
        print(f"Session ended with an error: {error}")


asyncio.run(main())
```

To bound how much subagents can add to `total_cost_usd`, set the [depth, concurrency, and spend limits](/docs/en/agent-sdk/subagents#cap-subagent-depth-concurrency-and-spend) on the query.

## Track per-step and per-model usage

The examples in this section use TypeScript field names. In Python, the equivalent fields are [`AssistantMessage.usage`](/docs/en/agent-sdk/python#assistantmessage) and `AssistantMessage.message_id` for per-step usage, and [`ResultMessage.model_usage`](/docs/en/agent-sdk/python#resultmessage) for per-model breakdowns.

### Track per-step usage

Each assistant message contains a nested `BetaMessage` (accessed via `message.message`) with an `id` and `usage` object with token counts. When Claude uses tools in parallel, multiple messages share the same `id` with identical usage data. Track which IDs you've already counted and skip duplicates to avoid inflated totals.

> [!WARNING]
>
> The deduplicated per-step values are accurate for input and cache tokens. Per-step `output_tokens` is a placeholder, so [read output tokens from the result message](#read-output-tokens-from-the-result-message).

The following example accumulates input tokens across all steps. It counts each unique main-loop message ID only once and skips subagent messages. It also adds up the output total from each result message, which covers the main loop for that result's turn:

```typescript theme={null}
import { query } from "@anthropic-ai/claude-agent-sdk";

const seenIds = new Set<string>();
let totalInputTokens = 0;
let resultOutputTokens = 0;

try {
  for await (const message of query({ prompt: "Summarize this project" })) {
    if (message.type === "assistant" && !message.parent_tool_use_id) {
      const msgId = message.message.id;

      // Parallel tool calls share the same ID, only count once
      if (!seenIds.has(msgId)) {
        seenIds.add(msgId);
        totalInputTokens += message.message.usage.input_tokens;
      }
    }
    if (message.type === "result") {
      // Per-step output_tokens is a placeholder; each result message
      // carries its turn's output total, and a call can emit several.
      resultOutputTokens += message.usage.output_tokens;
    }
  }
} catch (error) {
  // A single-shot query() throws after yielding an error result, so the
  // input total below still reflects the steps that ran before the failure.
  console.error(`Session ended with an error: ${error}`);
}

console.log(`Steps: ${seenIds.size}`);
console.log(`Input tokens: ${totalInputTokens}`);
console.log(`Output tokens: ${resultOutputTokens}`);
```

### Break down usage per model

The result message includes [`modelUsage`](/docs/en/agent-sdk/typescript#modelusage), a map of model name to per-model token counts and cost. This is useful when you run multiple models (for example, Haiku for subagents and Opus for the main agent) and want to see where tokens are going.

Each entry's `costBasis` says which price table priced that model's latest request: `list` for list price, `managed` for a [`modelPricing`](/docs/en/settings-reference#modelpricing) table, or `unknown` when neither matched the model ID. The field requires Claude Code v2.1.246 or later.

The following example runs a query and prints the cost and token breakdown for each model used:

```typescript theme={null}
import { query } from "@anthropic-ai/claude-agent-sdk";

try {
  for await (const message of query({ prompt: "Summarize this project" })) {
    if (message.type !== "result") continue;

    for (const [modelName, usage] of Object.entries(message.modelUsage)) {
      console.log(`${modelName}: $${usage.costUSD.toFixed(4)}`);
      console.log(`  Input tokens: ${usage.inputTokens}`);
      console.log(`  Output tokens: ${usage.outputTokens}`);
      console.log(`  Cache read: ${usage.cacheReadInputTokens}`);
      console.log(`  Cache creation: ${usage.cacheCreationInputTokens}`);
    }
  }
} catch (error) {
  // A single-shot query() throws after yielding an error result. If the
  // failure was an error result, the per-model breakdown above has already
  // printed; connection or process failures yield no result message.
  console.error(`Session ended with an error: ${error}`);
}
```

## Accumulate costs across multiple calls

Each `query()` call returns `total_cost_usd` on its results. How you combine the values depends on whether the calls share a session:

* **Independent calls, with no `resume` or `continue` option**: each call's results cover only that call, so add each call's last total yourself, as the examples below do.
* **Calls that resume the same session**: Claude Code saves the session's totals to its [transcript](/docs/en/sessions#where-transcripts-are-stored) when the process exits normally and restores them when a later call resumes or forks the session. Each result already includes the session's earlier spend. Read the latest result for the session total; summing results double-counts the restored spend. Before v2.1.277, a session that you resumed through the SDK or `claude -p` started its totals at zero, so each call's results covered only that call.

Either way, the combined figure is still a [client-side estimate](#estimates-not-billing).

In streaming input mode, read each call's total as described in [Track costs in streaming input mode](#track-costs-in-streaming-input-mode). For a call that ended in a crash, see [Recover totals after a session crash](#recover-totals-after-a-session-crash).

The following examples run two `query()` calls sequentially, add each call's last `total_cost_usd` to a running total, and print both the per-call and combined cost:

```typescript TypeScript theme={null}
import { query } from "@anthropic-ai/claude-agent-sdk";

// Track cumulative cost across multiple query() calls
let totalSpend = 0;

const prompts = [
  "Read the files in src/ and summarize the architecture",
  "List all exported functions in src/auth.ts"
];

for (const prompt of prompts) {
  // A call can yield more than one result, and total_cost_usd on each is the
  // call's running total. Keep the last one rather than summing them, and
  // skip any zeroed result from a crash.
  let callCost = 0;
  try {
    for await (const message of query({ prompt })) {
      if (message.type === "result" && message.total_cost_usd > 0) {
        callCost = message.total_cost_usd;
      }
    }
  } catch (error) {
    // A single-shot query() throws after yielding an error result. If the
    // failure was an error result, its cost is already in callCost;
    // connection or process failures yield no result message. Continue
    // with the next prompt.
    console.error(`Call failed: ${error}`);
  }
  totalSpend += callCost;
  console.log(`This call: $${callCost}`);
}

console.log(`Total spend: $${totalSpend.toFixed(4)}`);
```

```python Python theme={null}
from claude_agent_sdk import query, ResultMessage
import asyncio


async def main():
    # Track cumulative cost across multiple query() calls
    total_spend = 0.0

    prompts = [
        "Read the files in src/ and summarize the architecture",
        "List all exported functions in src/auth.ts",
    ]

    for prompt in prompts:
        # A call can yield more than one result, and total_cost_usd on each is
        # the call's running total. Keep the last one rather than summing them,
        # and skip any zeroed result from a crash.
        call_cost = 0.0
        try:
            async for message in query(prompt=prompt):
                if isinstance(message, ResultMessage) and message.total_cost_usd:
                    call_cost = message.total_cost_usd
        except Exception as error:
            # A single-shot query() raises after yielding an error result. If
            # the failure was an error result, its cost is already in call_cost;
            # connection or process failures yield no result message.
            # Continue with the next prompt.
            print(f"Call failed: {error}")
        total_spend += call_cost
        print(f"This call: ${call_cost}")

    print(f"Total spend: ${total_spend:.4f}")


asyncio.run(main())
```

## Handle errors, caching, and output token counts

For accurate cost tracking, account for the placeholder output count on assistant messages, the tokens a failed conversation consumed, and cache token pricing.

### Read output tokens from the result message

Claude Code builds each assistant message from the usage the API reported when the response began, so the message's `output_tokens` is only the count the API had reported at `message_start`, before the response was generated. One API response can produce several assistant messages, and every one of them carries that same placeholder.

The API reports the real output count at the end of the response, and Claude Code adds it to the result message. To get a call's main-loop output tokens, add up `usage.output_tokens` across its results, since each covers only its own turn. For a per-model breakdown that includes subagents, read `modelUsage`, or `model_usage` in Python, which is a running total like `total_cost_usd`.

### Track costs on failed conversations

Both success and error result messages include `usage` and `total_cost_usd`; in Python both fields are typed as optional, so check that they aren't `None` before you read them.

If a conversation fails midway, you still consumed tokens up to the point of failure. Read cost data from results with an error `subtype` as well as `success` results. On some error results, `usage` reports less than the call spent:

* **`error_during_execution` after a [session crash](#recover-totals-after-a-session-crash)**: every cost field may be zeroed.
* **`error_max_budget_usd`**: `usage` omits the response that crossed the budget. Read `total_cost_usd` or `modelUsage` instead, since both include it.

### Recover totals after a session crash

When the Claude Code process crashes, the call ends with no final result, or with an `error_during_execution` result that may carry zeroed `usage`, `total_cost_usd`, and `modelUsage`. Recover what you can from what arrived before the crash.

1. Use the result of the turn before the crash. In streaming input mode, it holds the running total described in [Track costs in streaming input mode](#track-costs-in-streaming-input-mode). Go to step 2 instead when that result can't help you:
   * No result arrived before the crash.
   * The turn before the crash was the `/clear` itself, so its result covers only the reset.
2. Sum the `usage` on the assistant messages instead, counting each API response once, as the [Track per-step usage](#track-per-step-usage) example does. In single-shot mode, sum all of them; in streaming input mode, sum the ones that arrived after the last result. This gives you the main loop's input and cache tokens. Subagent usage isn't recoverable this way, and neither are output tokens or USD cost, because [per-step `output_tokens` is a placeholder](#read-output-tokens-from-the-result-message).

### Track cache tokens

The Agent SDK automatically uses [prompt caching](https://platform.claude.com/docs/en/build-with-claude/prompt-caching) to reduce costs on repeated content. You do not need to configure caching yourself. The usage object includes two additional fields for cache tracking:

* `cache_creation_input_tokens`: tokens used to create new cache entries (charged at a higher rate than standard input tokens).
* `cache_read_input_tokens`: tokens read from existing cache entries (charged at a reduced rate).

Track these separately from `input_tokens` to understand caching savings. In TypeScript, these fields are typed on the [`Usage`](/docs/en/agent-sdk/typescript#usage) object. In Python, they appear as keys in the [`ResultMessage.usage`](/docs/en/agent-sdk/python#resultmessage) dict (for example, `message.usage.get("cache_read_input_tokens", 0)`).

### Extend the prompt cache TTL to one hour

Your own turns fall in the [main conversation TTL bucket](/docs/en/prompt-caching#which-ttl-each-request-gets), together with the helpers Claude Code runs inline with them. The requests Claude Code makes outside that conversation, such as [subagents](/docs/en/agent-sdk/subagents), have a [separate TTL control](/docs/en/prompt-caching#choose-the-ttl-yourself).

Cache entries for your own turns use a 5-minute TTL by default when you authenticate with an API key or run on Amazon Bedrock, Google Cloud's Agent Platform, Microsoft Foundry, or [Claude Platform on AWS](/docs/en/claude-platform-on-aws). If your workload runs many short sessions against the same system prompt and context with gaps longer than 5 minutes between them, the cache expires between sessions and each new session pays full input price.

To request a 1-hour TTL on cache writes, set the [`ENABLE_PROMPT_CACHING_1H`](/docs/en/env-vars) environment variable. You can export it in your shell or container environment, or pass it through `options.env`.

The following example enables 1-hour TTL for an agent running on Amazon Bedrock. Because it sets `CLAUDE_CODE_USE_BEDROCK`, it requires working AWS credentials for [Amazon Bedrock](/docs/en/amazon-bedrock); without them the query fails.

```python Python theme={null}
from claude_agent_sdk import ClaudeAgentOptions, query
import asyncio


async def main():
    options = ClaudeAgentOptions(
        env={
            "CLAUDE_CODE_USE_BEDROCK": "1",
            "ENABLE_PROMPT_CACHING_1H": "1",
        },
    )

    async for message in query(prompt="Summarize this project", options=options):
        print(message)


asyncio.run(main())
```

```typescript TypeScript theme={null}
import { query } from "@anthropic-ai/claude-agent-sdk";

const options = {
  env: {
    ...process.env,
    CLAUDE_CODE_USE_BEDROCK: "1",
    ENABLE_PROMPT_CACHING_1H: "1",
  },
};

for await (const message of query({ prompt: "Summarize this project", options })) {
  console.log(message);
}
```

Cache writes with a 1-hour TTL are billed at a higher rate than 5-minute writes, so enabling this trades higher write cost for more cache reads. See [prompt caching pricing](https://platform.claude.com/docs/en/build-with-claude/prompt-caching) for details. On a Claude subscription within your plan's included usage, you get the 1-hour TTL on your own turns, and on some of the helper requests Claude Code makes beside them, without setting this variable, and Claude Code drops those turns to the 5-minute TTL once you're drawing on [usage credits](https://support.claude.com/en/articles/12429409-extra-usage-for-paid-claude-plans).

`ENABLE_PROMPT_CACHING_1H` asks for the 1-hour TTL on every request in both buckets. To choose a TTL for each bucket separately, use these controls instead. Each takes `5m` or `1h` and takes precedence over `ENABLE_PROMPT_CACHING_1H`:

* Main conversation: the `CLAUDE_CODE_PROMPT_CACHE_TTL` [environment variable](/docs/en/env-vars), or the [`promptCacheTtl`](/docs/en/settings-reference#promptcachettl) setting
* Everything else: the `CLAUDE_CODE_SUBAGENT_PROMPT_CACHE_TTL` environment variable, or the [`subagentPromptCacheTtl`](/docs/en/settings-reference#subagentpromptcachettl) setting

Setting `promptCacheTtl` to `1h` keeps the 1-hour cache on the main conversation while you're drawing on usage credits. For the full precedence order, see [choose the TTL yourself](/docs/en/prompt-caching#choose-the-ttl-yourself).

## Related documentation

* [TypeScript SDK Reference](/docs/en/agent-sdk/typescript) - Complete API documentation
* [SDK Overview](/docs/en/agent-sdk/overview) - Getting started with the SDK
* [SDK Permissions](/docs/en/agent-sdk/permissions) - Managing tool permissions