# Give Claude custom tools
Source: https://code.claude.com/docs/en/agent-sdk/custom-tools

Define custom tools with the Claude Agent SDK's in-process MCP server so Claude can call your functions, hit your APIs, and perform domain-specific operations.

Custom tools extend the Agent SDK by letting you define your own functions that Claude can call during a conversation. Using the SDK's in-process MCP server, you can give Claude access to databases, external APIs, domain-specific logic, or any other capability your application needs.

## Quick reference

| What you want to do | Do this |
| :- | :- |
| Define a tool | Use [`@tool`](/docs/en/agent-sdk/python#tool) (Python) or [`tool()`](/docs/en/agent-sdk/typescript#tool) (TypeScript) with a name, description, schema, and handler. See [Create a custom tool](#create-a-custom-tool). |
| Make a parameter optional | Declare it optional in the schema and apply the default in the handler. See [Make a parameter optional](#make-a-parameter-optional). |
| Register a tool with Claude | Wrap in `create_sdk_mcp_server` / `createSdkMcpServer` and pass to `mcpServers` in `query()`. See [Call a custom tool](#call-a-custom-tool). |
| Pre-approve a tool | Add to your allowed tools. See [Configure allowed tools](#configure-allowed-tools). |
| Require approval for Claude's calls to a tool, or block them | In the TypeScript SDK, add a `permission_policy` for the tool to the config object that `createSdkMcpServer()` returns. See [Require approval for specific tools](#require-approval-for-specific-tools). |
| Remove a built-in tool from Claude's context | Pass a `tools` array listing only the built-ins you want. See [Configure allowed tools](#configure-allowed-tools). |
| Let Claude call tools in parallel | Set `readOnlyHint: true` on tools with no side effects. See [Add tool annotations](#add-tool-annotations). |
| Control the error message Claude reads | Return `isError: true` to compose the message instead of surfacing the raw exception. See [Handle errors](#handle-errors). |
| Return images or files | Use `image` or `resource` blocks in the content array. See [Return images and resources](#return-images-and-resources). |
| Return a machine-readable JSON result | Set `structuredContent` on the result. See [Return structured data](#return-structured-data). |
| Scale to many tools | Use [tool search](/docs/en/agent-sdk/tool-search) to load tools on demand. |

## Create a custom tool

A tool is defined by four parts, passed as arguments to the [`tool()`](/docs/en/agent-sdk/typescript#tool) helper in TypeScript or the [`@tool`](/docs/en/agent-sdk/python#tool) decorator in Python:

* **Name:** a unique identifier Claude uses to call the tool.
* **Description:** what the tool does. Claude reads this to decide when to call it.
* **Input schema:** the arguments the tool accepts, declared per language:
  * **TypeScript**: a [Zod schema](https://zod.dev/). The handler's `args` take their types from it. Call `.describe()` on a field to give it a description Claude sees.
  * **Python**: a dict mapping names to types, like `{"latitude": float}`, which the SDK converts to JSON Schema for you. Wrap a type in `Annotated`, like `{"latitude": Annotated[float, "Latitude coordinate"]}`, to give the field a description Claude sees. The decorator also accepts a full [JSON Schema](https://json-schema.org/understanding-json-schema/about) dict directly when you need enums, ranges, optional fields, or nested objects.
* **Handler:** the async function that runs when Claude calls the tool. It receives the validated arguments and must return an object with:
  * `content` (required): an array of result blocks, each with a `type` of `"text"`, `"image"`, `"audio"`, `"resource"`, or `"resource_link"`. See [Return images and resources](#return-images-and-resources) for non-text blocks.
  * `structuredContent` (optional): a JSON object holding the result as machine-readable data, returned alongside `content`. See [Return structured data](#return-structured-data).
  * `isError` (optional): set to `true` to signal a tool failure so Claude can react to it. See [Handle errors](#handle-errors).

After defining a tool, wrap it in a server with [`createSdkMcpServer`](/docs/en/agent-sdk/typescript#createsdkmcpserver) (TypeScript) or [`create_sdk_mcp_server`](/docs/en/agent-sdk/python#create_sdk_mcp_server) (Python). The server runs in-process inside your application, not as a separate process.

Python examples on this page that make HTTP requests use [httpx](https://www.python-httpx.org/). Add it with the package manager your project uses:

> [tab] Python (uv)
>
> ```bash theme={null}
> uv add httpx
> ```

> [tab] Python (pip)
>
> ```bash theme={null}
> pip install httpx
> ```

### Weather tool example

This example defines a `get_temperature` tool and wraps it in an MCP server, without passing the server to `query`. To run the tool, see [Call a custom tool](#call-a-custom-tool).

```python Python theme={null}
from typing import Annotated, Any
import httpx
from claude_agent_sdk import tool, create_sdk_mcp_server


# Define a tool: name, description, input schema, handler
@tool(
    "get_temperature",
    "Get the current temperature at a location",
    {
        "latitude": Annotated[float, "Latitude coordinate"],
        "longitude": Annotated[float, "Longitude coordinate"],
    },
)
async def get_temperature(args: dict[str, Any]) -> dict[str, Any]:
    async with httpx.AsyncClient() as client:
        response = await client.get(
            "https://api.open-meteo.com/v1/forecast",
            params={
                "latitude": args["latitude"],
                "longitude": args["longitude"],
                "current": "temperature_2m",
                "temperature_unit": "fahrenheit",
            },
        )
        data = response.json()

    # Return a content array - Claude sees this as the tool result
    return {
        "content": [
            {
                "type": "text",
                "text": f"Temperature: {data['current']['temperature_2m']}°F",
            }
        ]
    }


# Wrap the tool in an in-process MCP server
weather_server = create_sdk_mcp_server(
    name="weather",
    version="1.0.0",
    tools=[get_temperature],
)
```

```typescript TypeScript theme={null}
import { tool, createSdkMcpServer } from "@anthropic-ai/claude-agent-sdk";
import { z } from "zod";

// Define a tool: name, description, input schema, handler
const getTemperature = tool(
  "get_temperature",
  "Get the current temperature at a location",
  {
    latitude: z.number().describe("Latitude coordinate"), // .describe() adds a field description Claude sees
    longitude: z.number().describe("Longitude coordinate")
  },
  async (args) => {
    // args is typed from the schema: { latitude: number; longitude: number }
    const response = await fetch(
      `https://api.open-meteo.com/v1/forecast?latitude=${args.latitude}&longitude=${args.longitude}&current=temperature_2m&temperature_unit=fahrenheit`
    );
    const data: any = await response.json();

    // Return a content array - Claude sees this as the tool result
    return {
      content: [{ type: "text", text: `Temperature: ${data.current.temperature_2m}°F` }]
    };
  }
);

// Wrap the tool in an in-process MCP server
const weatherServer = createSdkMcpServer({
  name: "weather",
  version: "1.0.0",
  tools: [getTemperature]
});
```

See the [`tool()`](/docs/en/agent-sdk/typescript#tool) TypeScript reference or the [`@tool`](/docs/en/agent-sdk/python#tool) Python reference for full parameter details, including JSON Schema input formats and return value structure.

### Make a parameter optional

To make a parameter optional, declare it optional in the schema and apply the default in the handler:

* **TypeScript**: add `.optional()` to the Zod field.
* **Python**: the dict schema requires every key. Use the JSON Schema form, leave the parameter out of `required`, and read it with `args.get()`. For a typed schema with optional keys, see [TypedDict class](/docs/en/agent-sdk/python#input-schema-options).

The [`get_precipitation_chance` tool](#add-more-tools) shows both patterns.

### Call a custom tool

To call a custom tool, follow these steps:

1. Pass the MCP server you created to `query` using the `mcpServers` option.
2. List the tool's [fully qualified name](/docs/en/agent-sdk/mcp#tool-naming-convention) in `allowedTools` to [pre-approve](/docs/en/agent-sdk/permissions#allow-and-deny-rules) its calls. That name follows the convention `mcp__{server_name}__{tool_name}`, where `{server_name}` is the key you give the server in `mcpServers`. If the key contains characters such as `.` or spaces, replace them with `_` when you write `{server_name}`.

These snippets reuse the `weatherServer` from the [weather tool example](#weather-tool-example) to ask Claude what the weather is in a specific location.

```python Python theme={null}
import asyncio
from claude_agent_sdk import query, ClaudeAgentOptions, ResultMessage


async def main():
    options = ClaudeAgentOptions(
        mcp_servers={"weather": weather_server},
        allowed_tools=["mcp__weather__get_temperature"],
    )

    async for message in query(
        prompt="What's the temperature in San Francisco?",
        options=options,
    ):
        if isinstance(message, ResultMessage) and message.subtype == "success":
            print(message.result)


asyncio.run(main())
```

```typescript TypeScript theme={null}
import { query } from "@anthropic-ai/claude-agent-sdk";

for await (const message of query({
  prompt: "What's the temperature in San Francisco?",
  options: {
    mcpServers: { weather: weatherServer },
    allowedTools: ["mcp__weather__get_temperature"]
  }
})) {
  if (message.type === "result" && message.subtype === "success") {
    console.log(message.result);
  }
}
```

Combine this snippet with the tool and server definitions from the [weather tool example](#weather-tool-example) in one file, `weather.py` or `weather.ts`, then run it from your terminal:

> [tab] TypeScript
>
> ```bash theme={null}
> npx tsx weather.ts
> ```

> [tab] Python (uv)
>
> ```bash theme={null}
> uv run weather.py
> ```

> [tab] Python (pip)
>
> Activate the virtual environment where you installed the SDK, then run:
>
> ```bash theme={null}
> python weather.py
> ```

Claude calls `get_temperature` and the script prints a one-line answer with the current temperature in San Francisco.

### Add more tools

A server holds as many tools as you list in its `tools` array. With more than one tool on a server, you can list each one in `allowedTools` individually or use the wildcard `mcp__weather__*` to cover every tool the server exposes.

The example below defines a second tool, `get_precipitation_chance`, and replaces the `weatherServer` definition from the [weather tool example](#weather-tool-example) with one that lists both tools in the array.

```python Python theme={null}
# Define a second tool for the same server
@tool(
    "get_precipitation_chance",
    "Get the hourly precipitation probability for a location",
    {
        "type": "object",
        "properties": {
            "latitude": {"type": "number"},
            "longitude": {"type": "number"},
            "hours": {
                "type": "integer",
                "minimum": 1,
                "maximum": 24,
                "description": "How many hours of forecast to return",
            },
        },
        # 'hours' is left out of required, so Claude can omit it
        "required": ["latitude", "longitude"],
    },
)
async def get_precipitation_chance(args: dict[str, Any]) -> dict[str, Any]:
    # 'hours' isn't in required - read it with .get() to fall back to a default
    hours = args.get("hours", 12)
    async with httpx.AsyncClient() as client:
        response = await client.get(
            "https://api.open-meteo.com/v1/forecast",
            params={
                "latitude": args["latitude"],
                "longitude": args["longitude"],
                "hourly": "precipitation_probability",
                "forecast_days": 1,
            },
        )
        data = response.json()
    chances = data["hourly"]["precipitation_probability"][:hours]

    return {
        "content": [
            {
                "type": "text",
                "text": f"Next {hours} hours: {'%, '.join(map(str, chances))}%",
            }
        ]
    }


# Rebuild the server with both tools in the array
weather_server = create_sdk_mcp_server(
    name="weather",
    version="1.0.0",
    tools=[get_temperature, get_precipitation_chance],
)
```

```typescript TypeScript theme={null}
// Define a second tool for the same server
const getPrecipitationChance = tool(
  "get_precipitation_chance",
  "Get the hourly precipitation probability for a location",
  {
    latitude: z.number(),
    longitude: z.number(),
    hours: z
      .number()
      .int()
      .min(1)
      .max(24)
      .optional() // .optional() lets Claude omit the parameter
      .describe("How many hours of forecast to return")
  },
  async (args) => {
    const hours = args.hours ?? 12; // Apply the default in the handler
    const response = await fetch(
      `https://api.open-meteo.com/v1/forecast?latitude=${args.latitude}&longitude=${args.longitude}&hourly=precipitation_probability&forecast_days=1`
    );
    const data: any = await response.json();
    const chances = data.hourly.precipitation_probability.slice(0, hours);

    return {
      content: [{ type: "text", text: `Next ${hours} hours: ${chances.join("%, ")}%` }]
    };
  }
);

// Rebuild the server with both tools in the array
const weatherServer = createSdkMcpServer({
  name: "weather",
  version: "1.0.0",
  tools: [getTemperature, getPrecipitationChance]
});
```

[Tool search](/docs/en/agent-sdk/tool-search) is on by default and defers SDK MCP tools: Claude sees each tool's name in a compact list and loads its full schema on demand. With tool search disabled, every tool in this array consumes context window space on every turn. In TypeScript, pass `alwaysLoad: true` in the `extras` argument of [`tool()`](/docs/en/agent-sdk/typescript#tool) or in the options of [`createSdkMcpServer()`](/docs/en/agent-sdk/typescript#createsdkmcpserver) to keep a tool's full schema in the initial prompt.

### Add tool annotations

[Tool annotations](https://modelcontextprotocol.io/docs/concepts/tools#tool-annotations) are optional metadata describing how a tool behaves. Pass them as the fifth argument to `tool()` helper in TypeScript or via the `annotations` keyword argument for the `@tool` decorator in Python. All hint fields are Booleans.

| Field | Default | Meaning |
| :- | :- | :- |
| `readOnlyHint` | `false` | Tool does not modify its environment. Controls whether the tool can be called in parallel with other read-only tools. |
| `destructiveHint` | `true` | Tool may perform destructive updates. Set it to `true` explicitly on any tool you [mark `always_ask`](#require-approval-for-specific-tools). |
| `idempotentHint` | `false` | Repeated calls with the same arguments have no additional effect. |
| `openWorldHint` | `true` | Tool reaches systems outside your process. |

Annotations are metadata, not enforcement. A tool marked `readOnlyHint: true` can still write to disk if that's what the handler does. Keep the annotation accurate to the handler.

This example adds `readOnlyHint` to the `get_temperature` tool from the [weather tool example](#weather-tool-example).

```python Python theme={null}
from claude_agent_sdk import tool, ToolAnnotations


@tool(
    "get_temperature",
    "Get the current temperature at a location",
    {"latitude": float, "longitude": float},
    annotations=ToolAnnotations(
        readOnlyHint=True
    ),  # Lets Claude batch this with other read-only calls
)
async def get_temperature(args):
    return {"content": [{"type": "text", "text": "..."}]}
```

```typescript TypeScript theme={null}
import { tool } from "@anthropic-ai/claude-agent-sdk";
import { z } from "zod";

tool(
  "get_temperature",
  "Get the current temperature at a location",
  { latitude: z.number(), longitude: z.number() },
  async (args) => ({ content: [{ type: "text", text: `...` }] }),
  { annotations: { readOnlyHint: true } } // Lets Claude batch this with other read-only calls
);
```

See `ToolAnnotations` in the [TypeScript](/docs/en/agent-sdk/typescript#toolannotations) or [Python](/docs/en/agent-sdk/python#toolannotations) reference.

## Control tool access

The [weather tool example](#weather-tool-example) registered a server and listed tools in `allowedTools`. This section covers how to scope access when you have multiple tools or want to restrict built-ins. For how tool names are constructed, see [Call a custom tool](#call-a-custom-tool).

### Configure allowed tools

You control two layers with the `tools`, `allowedTools`, and `disallowedTools` options:

* **Availability**: whether a tool appears in Claude's context. To change it, use the `tools` option or list a bare built-in name such as `"Bash"` in `disallowedTools`.
* **Permission**: whether Claude Code approves a call when Claude makes it. To change it, use `allowedTools` or a scoped `disallowedTools` rule such as `"Bash(rm *)"`.

| Option | Layer | Effect |
| :- | :- | :- |
| `tools: ["Read", "Grep"]` | Availability | Only the listed built-ins are in Claude's context. Unlisted built-ins are removed. MCP tools are unaffected. |
| `tools: []` | Availability | All built-ins are removed. Claude can only use your MCP tools. |
| allowed tools | Permission | Listed tools are pre-approved, apart from the [calls that no allow rule approves](/docs/en/agent-sdk/permissions#calls-an-allow-rule-never-approves). Calls to tools you leave out of the list go through the [permission flow](/docs/en/agent-sdk/permissions). |
| disallowed tools | Both | A bare built-in name such as `"Bash"` removes the tool from Claude's context. A scoped rule such as `"Bash(rm *)"` leaves the tool in context and denies the calls that match it [as written](/docs/en/permissions#bash-rule-limits). |

To remove a built-in from Claude's context, omit it from `tools` or list its bare name in `disallowedTools` (TypeScript) or `disallowed_tools` (Python). For the full evaluation order, see [Configure permissions](/docs/en/agent-sdk/permissions#how-permissions-are-evaluated).

### Require approval for specific tools

Set a tool's `permission_policy` field to `always_ask`, and `allowedTools` stops approving that tool's calls, so they can reach your [`canUseTool`](/docs/en/agent-sdk/user-input) callback. Set `always_deny` instead to [block Claude's calls to the tool](/docs/en/agent-sdk/typescript#permission-policy-values). The field is TypeScript-only and requires Agent SDK v0.3.301 or later.

Put the policy entry in a `tools` array on the config object `createSdkMcpServer()` returns, not in the `tools` option you pass into that function. This example spreads `weatherServer` from the [weather tool example](#weather-tool-example) and adds a `tools` array giving `get_temperature` the `always_ask` policy:

```typescript TypeScript theme={null}
options: {
  mcpServers: {
    weather: {
      ...weatherServer,
      tools: [{ name: "get_temperature", permission_policy: "always_ask" as const }]
    }
  },
  allowedTools: ["mcp__weather__get_temperature"],
  permissionMode: "default",
  canUseTool: async (toolName, input) => {
    console.log(`Approval requested for ${toolName}`);
    return { behavior: "allow", updatedInput: input };
  }
}
```

To try the policy, replace the `options` in the [Call a custom tool](#call-a-custom-tool) script with this example's `options`, then run that script from your terminal. The script prints `Approval requested for mcp__weather__get_temperature`, followed by Claude's answer about the temperature. For a complete script, see the [TypeScript reference](/docs/en/agent-sdk/typescript#mcpsdkserverconfigwithinstance).

If you use `auto` or `plan` [permission mode](/docs/en/agent-sdk/permissions#permission-modes), set `destructiveHint: true` in the tool's [annotations](#add-tool-annotations) to keep the [auto mode classifier](/docs/en/permission-modes#eliminate-prompts-with-auto-mode) from approving calls in place of your callback. Otherwise the classifier can approve some `always_ask` calls, under [conditions listed in the TypeScript reference](/docs/en/agent-sdk/typescript#permission-modes-that-can-approve-an-always_ask-call). Set the hint explicitly, because an unset `destructiveHint` counts as `false` for `always_ask` calls rather than defaulting to `true`.

## Handle errors

A handler error doesn't stop the agent loop. The SDK's in-process MCP server catches uncaught exceptions and returns them as error results, so how you report an error determines what Claude reads, not whether the query fails:

| What happens | Result |
| :- | :- |
| Handler throws an uncaught exception | The MCP server converts it to an error result carrying the raw exception message. Claude sees that message, and the agent loop continues. |
| Handler catches the error and returns `isError: true` (TS) / `"is_error": True` (Python) | Claude sees the message you compose. You can add context the raw exception lacks, such as which request failed or what to try instead. |

In both cases Claude can retry, try a different tool, or explain the failure. Catch errors yourself when the raw exception message isn't enough for Claude to act on.

The example below catches two kinds of failures inside the handler and composes the error message Claude reads. A non-200 HTTP status is caught from the response and returned as an error result. A network error or invalid JSON is caught by the surrounding `try/except` (Python) or `try/catch` (TypeScript) and also returned as an error result. In both cases Claude receives a message that describes the failure instead of a bare exception string.

```python Python theme={null}
import json
import httpx
from typing import Any
from claude_agent_sdk import tool


@tool(
    "fetch_data",
    "Fetch data from an API",
    {"endpoint": str},  # Simple schema
)
async def fetch_data(args: dict[str, Any]) -> dict[str, Any]:
    try:
        async with httpx.AsyncClient() as client:
            response = await client.get(args["endpoint"])
            if response.status_code != 200:
                # Return the failure as a tool result so Claude can react to it.
                # is_error marks this as a failed call rather than odd-looking data.
                return {
                    "content": [
                        {
                            "type": "text",
                            "text": f"API error: {response.status_code} {response.reason_phrase}",
                        }
                    ],
                    "is_error": True,
                }

            data = response.json()
            return {"content": [{"type": "text", "text": json.dumps(data, indent=2)}]}
    except Exception as e:
        # Composes the message Claude reads. An uncaught exception would
        # reach Claude as the raw str(e) with no context.
        return {
            "content": [{"type": "text", "text": f"Failed to fetch data: {str(e)}"}],
            "is_error": True,
        }
```

```typescript TypeScript theme={null}
import { tool } from "@anthropic-ai/claude-agent-sdk";
import { z } from "zod";

tool(
  "fetch_data",
  "Fetch data from an API",
  {
    endpoint: z.string().url().describe("API endpoint URL")
  },
  async (args) => {
    try {
      const response = await fetch(args.endpoint);

      if (!response.ok) {
        // Return the failure as a tool result so Claude can react to it.
        // isError marks this as a failed call rather than odd-looking data.
        return {
          content: [
            {
              type: "text",
              text: `API error: ${response.status} ${response.statusText}`
            }
          ],
          isError: true
        };
      }

      const data = await response.json();
      return {
        content: [
          {
            type: "text",
            text: JSON.stringify(data, null, 2)
          }
        ]
      };
    } catch (error) {
      // Composes the message Claude reads. An uncaught throw would
      // reach Claude as the raw error message with no context.
      return {
        content: [
          {
            type: "text",
            text: `Failed to fetch data: ${error instanceof Error ? error.message : String(error)}`
          }
        ],
        isError: true
      };
    }
  }
);
```

## Return images and resources

The `content` array in a tool result accepts `text`, `image`, `audio`, `resource`, and `resource_link` blocks. You can mix them in the same response. In TypeScript, the SDK saves audio blocks to disk and Claude receives a text block with the saved file path; in Python, the SDK drops audio blocks from the tool result and logs a warning.

Claude receives each resource link block as a text block containing the link's name, URI, and description. Your application gets the links from these places:

* **TypeScript**: read the links from the [`resourceLinks`](/docs/en/agent-sdk/typescript#sdkusermessage) array in the user message's `tool_use_result` field.
* **Python**: for an `@tool` handler, read the links from the tool result's text blocks. For a standalone server, see the [`resourceLinks` key](/docs/en/agent-sdk/python#usermessage).

### Images

An image block carries the image bytes inline, encoded as base64. There is no URL field. To return an image that lives at a URL, fetch it in the handler, read the response bytes, and base64-encode them before returning. A PNG, JPEG, GIF, or WebP image reaches Claude as visual input; an image of any other type is saved to disk and Claude receives its file path as text instead.

| Field | Type | Notes |
| :- | :- | :- |
| `type` | `"image"` | |
| `data` | `string` | Base64-encoded bytes. Raw base64 only, no `data:image/...;base64,` prefix |
| `mimeType` | `string` | Required. For example `image/png`, `image/jpeg`, `image/webp`, `image/gif` |

```python Python theme={null}
import base64
import httpx
from claude_agent_sdk import tool


# Define a tool that fetches an image from a URL and returns it to Claude
@tool("fetch_image", "Fetch an image from a URL and return it to Claude", {"url": str})
async def fetch_image(args):
    async with httpx.AsyncClient() as client:  # Fetch the image bytes
        response = await client.get(args["url"])

    return {
        "content": [
            {
                "type": "image",
                "data": base64.b64encode(response.content).decode(
                    "ascii"
                ),  # Base64-encode the raw bytes
                "mimeType": response.headers.get(
                    "content-type", "image/png"
                ),  # Read MIME type from the response
            }
        ]
    }
```

```typescript TypeScript theme={null}
import { tool } from "@anthropic-ai/claude-agent-sdk";
import { z } from "zod";

tool(
  "fetch_image",
  "Fetch an image from a URL and return it to Claude",
  {
    url: z.string().url()
  },
  async (args) => {
    const response = await fetch(args.url); // Fetch the image bytes
    const buffer = Buffer.from(await response.arrayBuffer()); // Read into a Buffer for base64 encoding
    const mimeType = response.headers.get("content-type") ?? "image/png";

    return {
      content: [
        {
          type: "image",
          data: buffer.toString("base64"), // Base64-encode the raw bytes
          mimeType
        }
      ]
    };
  }
);
```

### Resources

A resource block embeds a piece of content identified by a URI. The actual content rides in the block's `text` or `blob` field. Use this when your tool produces a generated file or a record from an external system.

| Field | Type | Notes |
| :- | :- | :- |
| `type` | `"resource"` | |
| `resource.uri` | `string` | Identifier for the content. Any URI scheme |
| `resource.text` | `string` | The content, if it's text. Provide this or `blob`, not both |
| `resource.blob` | `string` | The content base64-encoded, if it's binary. TypeScript only: the Python SDK drops binary resources from the tool result and logs a warning |
| `resource.mimeType` | `string` | Optional |

This example shows a resource block returned from inside a tool handler. The SDK doesn't read from the example's URI, `file:///tmp/report.md`.

```typescript TypeScript theme={null}
return {
  content: [
    {
      type: "resource",
      resource: {
        uri: "file:///tmp/report.md", // Label for Claude to reference, not a path the SDK reads
        mimeType: "text/markdown",
        text: "# Report\n..." // The actual content, inline
      }
    }
  ]
};
```

```python Python theme={null}
return {
    "content": [
        {
            "type": "resource",
            "resource": {
                "uri": "file:///tmp/report.md",  # Not a path the SDK reads
                "mimeType": "text/markdown",
                "text": "# Report\n...",  # The actual content, inline
            },
        }
    ]
}
```

These block shapes come from the MCP `CallToolResult` type. See the [MCP specification](https://modelcontextprotocol.io/specification/2025-06-18/server/tools#tool-result) for the full definition.

## Return structured data

`structuredContent` is an optional JSON object on the result, separate from the `content` array. Use it to return raw values that Claude can read as exact fields instead of parsing them out of a text string or image. For Python handlers, see [Structured content in Python](#structured-content-in-python).

When a TypeScript `tool()` handler succeeds and sets a non-empty `structuredContent` object, Claude receives the JSON in place of the result's text blocks, plus its image and resource blocks.

This handler returns a chart's data points in `structuredContent` and the chart as an image block from `chartPngBuffer`, a `Buffer` of the rendered PNG bytes:

```typescript TypeScript theme={null}
return {
  content: [
    {
      type: "image",
      data: chartPngBuffer.toString("base64"),
      mimeType: "image/png"
    }
  ],
  structuredContent: {
    series: "temperature_2m",
    unit: "fahrenheit",
    points: [62.1, 63.4, 65.0, 64.2]
  }
};
```

### Structured content in Python

The Python `@tool` decorator forwards only `content` and `is_error` from the handler's return dict. To send JSON to Claude, return a text block that contains the JSON.

To read structured data from the `tool_use_result` field in your application, return `structuredContent` from one of these servers:

* **Standalone server**: run a separate [MCP server](/docs/en/agent-sdk/mcp) and connect to it.
* **In-process server**: create an `mcp.server.Server` object and pass it in an [`McpSdkServerConfig`](/docs/en/agent-sdk/python#mcpsdkserverconfig). Requires Python Agent SDK 0.2.140 or later.

When a successful call to either server returns a non-empty `structuredContent` object, Claude receives that JSON in place of any text blocks in the `content` array.

## Example: unit converter

This tool converts values between units of length, temperature, and weight. A user can ask "convert 100 kilometers to miles" or "what is 72°F in Celsius," and Claude picks the right unit type and units from the request.

It demonstrates two patterns:

* **Enum schemas:** `unit_type` is constrained to a fixed set of values. In TypeScript, use `z.enum()`. In Python, the dict schema doesn't support enums, so the full JSON Schema dict is required.
* **Unsupported input handling:** when a conversion pair isn't found, the handler returns `isError: true` so Claude can tell the user what went wrong rather than treating a failure as a normal result.

```python Python theme={null}
from typing import Any
from claude_agent_sdk import tool, create_sdk_mcp_server


# z.enum() in TypeScript becomes an "enum" constraint in JSON Schema.
# The dict schema has no equivalent, so full JSON Schema is required.
@tool(
    "convert_units",
    "Convert a value from one unit to another",
    {
        "type": "object",
        "properties": {
            "unit_type": {
                "type": "string",
                "enum": ["length", "temperature", "weight"],
                "description": "Category of unit",
            },
            "from_unit": {
                "type": "string",
                "description": "Unit to convert from, e.g. kilometers, fahrenheit, pounds",
            },
            "to_unit": {"type": "string", "description": "Unit to convert to"},
            "value": {"type": "number", "description": "Value to convert"},
        },
        "required": ["unit_type", "from_unit", "to_unit", "value"],
    },
)
async def convert_units(args: dict[str, Any]) -> dict[str, Any]:
    conversions = {
        "length": {
            "kilometers_to_miles": lambda v: v * 0.621371,
            "miles_to_kilometers": lambda v: v * 1.60934,
            "meters_to_feet": lambda v: v * 3.28084,
            "feet_to_meters": lambda v: v * 0.3048,
        },
        "temperature": {
            "celsius_to_fahrenheit": lambda v: (v * 9) / 5 + 32,
            "fahrenheit_to_celsius": lambda v: (v - 32) * 5 / 9,
            "celsius_to_kelvin": lambda v: v + 273.15,
            "kelvin_to_celsius": lambda v: v - 273.15,
        },
        "weight": {
            "kilograms_to_pounds": lambda v: v * 2.20462,
            "pounds_to_kilograms": lambda v: v * 0.453592,
            "grams_to_ounces": lambda v: v * 0.035274,
            "ounces_to_grams": lambda v: v * 28.3495,
        },
    }

    key = f"{args['from_unit']}_to_{args['to_unit']}"
    fn = conversions.get(args["unit_type"], {}).get(key)

    if not fn:
        return {
            "content": [
                {
                    "type": "text",
                    "text": f"Unsupported conversion: {args['from_unit']} to {args['to_unit']}",
                }
            ],
            "is_error": True,
        }

    result = fn(args["value"])
    return {
        "content": [
            {
                "type": "text",
                "text": f"{args['value']} {args['from_unit']} = {result:.4f} {args['to_unit']}",
            }
        ]
    }


converter_server = create_sdk_mcp_server(
    name="converter",
    version="1.0.0",
    tools=[convert_units],
)
```

```typescript TypeScript theme={null}
import { tool, createSdkMcpServer } from "@anthropic-ai/claude-agent-sdk";
import { z } from "zod";

const convert = tool(
  "convert_units",
  "Convert a value from one unit to another",
  {
    unit_type: z.enum(["length", "temperature", "weight"]).describe("Category of unit"),
    from_unit: z
      .string()
      .describe("Unit to convert from, e.g. kilometers, fahrenheit, pounds"),
    to_unit: z.string().describe("Unit to convert to"),
    value: z.number().describe("Value to convert")
  },
  async (args) => {
    type Conversions = Record<string, Record<string, (v: number) => number>>;

    const conversions: Conversions = {
      length: {
        kilometers_to_miles: (v) => v * 0.621371,
        miles_to_kilometers: (v) => v * 1.60934,
        meters_to_feet: (v) => v * 3.28084,
        feet_to_meters: (v) => v * 0.3048
      },
      temperature: {
        celsius_to_fahrenheit: (v) => (v * 9) / 5 + 32,
        fahrenheit_to_celsius: (v) => ((v - 32) * 5) / 9,
        celsius_to_kelvin: (v) => v + 273.15,
        kelvin_to_celsius: (v) => v - 273.15
      },
      weight: {
        kilograms_to_pounds: (v) => v * 2.20462,
        pounds_to_kilograms: (v) => v * 0.453592,
        grams_to_ounces: (v) => v * 0.035274,
        ounces_to_grams: (v) => v * 28.3495
      }
    };

    const key = `${args.from_unit}_to_${args.to_unit}`;
    const fn = conversions[args.unit_type]?.[key];

    if (!fn) {
      return {
        content: [
          {
            type: "text",
            text: `Unsupported conversion: ${args.from_unit} to ${args.to_unit}`
          }
        ],
        isError: true
      };
    }

    const result = fn(args.value);
    return {
      content: [
        {
          type: "text",
          text: `${args.value} ${args.from_unit} = ${result.toFixed(4)} ${args.to_unit}`
        }
      ]
    };
  }
);

const converterServer = createSdkMcpServer({
  name: "converter",
  version: "1.0.0",
  tools: [convert]
});
```

Once the server is defined, pass it to `query` the same way as the weather example. This example sends three different prompts in a loop to show the same tool handling different unit types. For each response, it inspects `AssistantMessage` objects (which contain the tool calls Claude made during that turn) and prints each `ToolUseBlock` before printing the final `ResultMessage` text. This lets you see when Claude is using the tool versus answering from its own knowledge.

Because [tool search](/docs/en/agent-sdk/tool-search) is on by default, the output may also include a `ToolSearch` call as Claude loads the deferred tool schema.

```python Python theme={null}
import asyncio
from claude_agent_sdk import (
    query,
    ClaudeAgentOptions,
    ResultMessage,
    AssistantMessage,
    ToolUseBlock,
)


async def main():
    options = ClaudeAgentOptions(
        mcp_servers={"converter": converter_server},
        allowed_tools=["mcp__converter__convert_units"],
    )

    prompts = [
        "Convert 100 kilometers to miles.",
        "What is 72°F in Celsius?",
        "How many pounds is 5 kilograms?",
    ]

    for prompt in prompts:
        try:
            async for message in query(prompt=prompt, options=options):
                if isinstance(message, AssistantMessage):
                    for block in message.content:
                        if isinstance(block, ToolUseBlock):
                            print(f"[tool call] {block.name}({block.input})")
                elif isinstance(message, ResultMessage) and message.subtype == "success":
                    print(f"Q: {prompt}\nA: {message.result}\n")
        except Exception as error:
            # A single-shot query() raises after yielding an error result. Only success
            # results are printed above, so handle the failure here and continue with
            # the next prompt.
            print(f"Call failed: {error}")


asyncio.run(main())
```

```typescript TypeScript theme={null}
import { query } from "@anthropic-ai/claude-agent-sdk";

const prompts = [
  "Convert 100 kilometers to miles.",
  "What is 72°F in Celsius?",
  "How many pounds is 5 kilograms?"
];

for (const prompt of prompts) {
  try {
    for await (const message of query({
      prompt,
      options: {
        mcpServers: { converter: converterServer },
        allowedTools: ["mcp__converter__convert_units"]
      }
    })) {
      if (message.type === "assistant") {
        for (const block of message.message.content) {
          if (block.type === "tool_use") {
            console.log(`[tool call] ${block.name}`, block.input);
          }
        }
      } else if (message.type === "result" && message.subtype === "success") {
        console.log(`Q: ${prompt}\nA: ${message.result}\n`);
      }
    }
  } catch (error) {
    // A single-shot query() throws after yielding an error result. Only success
    // results are logged above, so handle the failure here and continue with
    // the next prompt.
    console.error(`Call failed: ${error}`);
  }
}
```

## Next steps

You can mix the patterns on this page in the same server: a single server can hold a database tool, an API gateway tool, and an image renderer alongside each other.

From here:

* If your server grows to dozens of tools, see [tool search](/docs/en/agent-sdk/tool-search) to defer loading them until Claude needs them.
* To connect to external MCP servers (filesystem, GitHub, Slack) instead of building your own, see [Connect MCP servers](/docs/en/agent-sdk/mcp).
* To control which tools run automatically versus requiring approval, see [Configure permissions](/docs/en/agent-sdk/permissions).