# Examples
Source: https://code.claude.com/docs/en/agent-sdk/examples

Find a complete, runnable Agent SDK project or a guided recipe in the Claude Cookbook that matches what you want to build.

This page routes you to complete, runnable Agent SDK projects and guided Claude Cookbook recipes. The applications live in the [`claude-agent-sdk-demos`](https://github.com/anthropics/claude-agent-sdk-demos) repo, and Python recipes live in the [Claude Cookbook](https://platform.claude.com/cookbook).

## Run a minimal agent first

If you haven't built anything with the SDK yet, start with one of these before a full application:

* [Agent SDK quickstart](/docs/en/agent-sdk/quickstart): build your first working agent in TypeScript or Python, with setup steps included. The agent finds and fixes bugs in a sample file.

* [Hello World](https://github.com/anthropics/claude-agent-sdk-demos/tree/main/hello-world): a minimal TypeScript project to clone when you want to start from repo code

## Explore a demo application

The applications in [`claude-agent-sdk-demos`](https://github.com/anthropics/claude-agent-sdk-demos) are demos for local development, from an email client to a multi-agent research system. Clone the demo whose shape matches what you're building.

## Fork a complete project

To build a shopping agent or a merchant agent with the Python SDK, start from the [Claude for commerce reference implementation](https://platform.claude.com/docs/en/about-claude/use-case-guides/commerce-agents).

## Work through a Python recipe

The Claude Cookbook's Agent SDK series is a sequence of recipes, each a Python notebook, that progresses from a simple research agent to sophisticated multi-agent systems. Each notebook builds on the previous one, introducing new concepts and capabilities. Start with [the one-liner research agent](https://platform.claude.com/cookbook/claude-agent-sdk-00-the-one-liner-research-agent) and work forward.

For recipes across Claude products, see the full [Claude Cookbook](https://platform.claude.com/cookbook).