# Rewind file changes with checkpointing
Source: https://code.claude.com/docs/en/agent-sdk/file-checkpointing

Track file changes during agent sessions and restore files to any previous state

File checkpointing tracks file modifications made through the [Write](/docs/en/tools-reference#write-tool-behavior), [Edit](/docs/en/tools-reference#edit-tool-behavior), and [NotebookEdit](/docs/en/tools-reference#notebookedit-tool-behavior) tools during an agent session, allowing you to rewind files to any previous state. To watch a rewind restore a file, jump to the [interactive example](#try-it-out).

> [!WARNING]
>
> `rewindFiles()` doesn't undo what `sed -i` or another Bash command did to a file, unless a tool such as Write or Edit had modified that file in the main conversation. [Subagent](/docs/en/agent-sdk/subagents) edits aren't tracked, while edits from a [skill with `context: fork`](/docs/en/skills#run-skills-in-a-subagent) running in the foreground are.

## How checkpointing works

When you enable file checkpointing, the SDK creates backups of files before modifying them through the Write, Edit, or NotebookEdit tools. Each prompt that starts a turn is a checkpoint, and its user message's UUID is the restore point.

> [!NOTE]
>
> File rewinding restores files on disk to a previous state. It does not rewind the conversation itself. The conversation history and context remain intact after calling `rewindFiles()` (TypeScript) or `rewind_files()` (Python).

When you rewind to a checkpoint, Claude Code deletes the files it created and restores the files it modified to their content at that point. Claude Code skips some files, such as symlinks, hard links, files whose parent directory now resolves to another location, and files whose backup it can't read safely. [`RewindFilesResult`](/docs/en/agent-sdk/typescript#rewindfilesresult) counts skips of these kinds in its `skippedLinks` field. Skipping requires Claude Code v2.1.216 or later.

## Implement checkpointing

To use file checkpointing, enable it in your options, capture checkpoint UUIDs from the response stream, then call `rewindFiles()` (TypeScript) or `rewind_files()` (Python) when you need to restore.

The examples in this section use the prompt "Refactor the authentication module". Run them in a project that contains an authentication module, or change the prompt to name files that exist in your project, so you can watch files change and see the rewind restore them.

This example enables checkpointing, captures the checkpoint UUID and session ID from the response stream, then resumes the session later to rewind files. The example's numbered comments match the steps that follow.

```python Python theme={null}
import asyncio
from claude_agent_sdk import (
    ClaudeSDKClient,
    ClaudeAgentOptions,
    UserMessage,
    ResultMessage,
)


async def main():
    # Step 1: Enable checkpointing
    options = ClaudeAgentOptions(
        enable_file_checkpointing=True,
        permission_mode="acceptEdits",  # Auto-accept file edits without prompting
        extra_args={
            "replay-user-messages": None
        },  # Required to receive checkpoint UUIDs in the response stream
    )

    checkpoint_id = None
    session_id = None

    # Run the query and capture checkpoint UUID and session ID
    async with ClaudeSDKClient(options) as client:
        await client.query("Refactor the authentication module")

        # Step 2: Capture checkpoint UUID from the first user message
        async for message in client.receive_response():
            if isinstance(message, UserMessage) and message.uuid and not checkpoint_id:
                checkpoint_id = message.uuid
            if isinstance(message, ResultMessage) and not session_id:
                session_id = message.session_id

    # Step 3: Later, rewind by resuming the session with an empty prompt
    if checkpoint_id and session_id:
        async with ClaudeSDKClient(
            ClaudeAgentOptions(enable_file_checkpointing=True, resume=session_id)
        ) as client:
            await client.query("")  # Empty prompt to open the connection
            async for message in client.receive_response():
                await client.rewind_files(checkpoint_id)
                break
        print(f"Rewound to checkpoint: {checkpoint_id}")


asyncio.run(main())
```

```typescript TypeScript theme={null}
import { query } from "@anthropic-ai/claude-agent-sdk";

async function main() {
  // Step 1: Enable checkpointing
  const opts = {
    enableFileCheckpointing: true,
    permissionMode: "acceptEdits" as const, // Auto-accept file edits without prompting
    extraArgs: { "replay-user-messages": null } // Required to receive checkpoint UUIDs in the response stream
  };

  const response = query({
    prompt: "Refactor the authentication module",
    options: opts
  });

  let checkpointId: string | undefined;
  let sessionId: string | undefined;

  // Step 2: Capture checkpoint UUID from the first user message
  try {
    for await (const message of response) {
      if (message.type === "user" && message.uuid && !checkpointId) {
        checkpointId = message.uuid;
      }
      if ("session_id" in message && !sessionId) {
        sessionId = message.session_id;
      }
    }
  } catch (error) {
    // A single-shot query() throws after yielding an error result. If the
    // failure was an error result, sessionId and checkpointId were already
    // captured by the loop above; connection or process failures yield no
    // result message.
    console.error(`Session ended with an error: ${error}`);
  }

  // Step 3: Later, rewind by resuming the session with an empty prompt
  if (checkpointId && sessionId) {
    const rewindQuery = query({
      prompt: "", // Empty prompt to open the connection
      options: { ...opts, resume: sessionId }
    });

    for await (const msg of rewindQuery) {
      await rewindQuery.rewindFiles(checkpointId);
      break;
    }
    console.log(`Rewound to checkpoint: ${checkpointId}`);
  }
}

main();
```

**1. Enable checkpointing**

Configure your SDK options to enable checkpointing and receive checkpoint UUIDs:

| Option | Python | TypeScript | Description |
| - | - | - | - |
| Enable checkpointing | `enable_file_checkpointing=True` | `enableFileCheckpointing: true` | Tracks file changes for rewinding |
| Receive checkpoint UUIDs | `extra_args={"replay-user-messages": None}` | `extraArgs: { 'replay-user-messages': null }` | Required to get user message UUIDs in the stream |

The lead example under [Implement checkpointing](#implement-checkpointing) also sets the permission mode to `acceptEdits`, which approves the agent's file edits without a prompt. For more information, see [Permission modes](/docs/en/agent-sdk/permissions#permission-modes).

**2. Capture checkpoint UUID and session ID**

With the `replay-user-messages` option set, each [replayed prompt](/docs/en/agent-sdk/typescript#sdkusermessagereplay) that your app sends to start a turn has a UUID that serves as a checkpoint. User messages that carry tool results have a UUID too, but it isn't a checkpoint.

For most use cases, capture the first user message UUID (`message.uuid`); rewinding to it restores the tracked files to their original state. To store multiple checkpoints and rewind to intermediate states, see [Multiple restore points](#multiple-restore-points).

Capturing the session ID (`message.session_id`) is optional; you only need it if you want to rewind later, after the stream completes. If you're calling `rewindFiles()` immediately while still processing messages (as the example in [Checkpoint before risky operations](#checkpoint-before-risky-operations) does), you can skip capturing the session ID.

**3. Rewind files**

To rewind after the stream completes, resume the session with an empty prompt and call `rewind_files()` (Python) or `rewindFiles()` (TypeScript) with your checkpoint UUID. Enable checkpointing on the resumed session's options too, and call rewind from inside the response loop. You can also rewind during the stream. See [Checkpoint before risky operations](#checkpoint-before-risky-operations) for that pattern.

If you capture the session ID and checkpoint ID, you can also rewind from the CLI. This command requires the `claude` executable, which comes from [installing Claude Code](/docs/en/setup). The SDK enables checkpointing for you, but when you run `claude -p` directly you must set the `CLAUDE_CODE_ENABLE_SDK_FILE_CHECKPOINTING` environment variable:

```bash theme={null}
CLAUDE_CODE_ENABLE_SDK_FILE_CHECKPOINTING=true claude -p --resume <session-id> --rewind-files <checkpoint-uuid>
```

The `--rewind-files` flag doesn't appear in `claude --help` output, but the CLI accepts it as shown. When the rewind succeeds, the command prints `Files rewound to state at message <checkpoint-uuid>` and exits without sending a prompt.

## Common patterns

These patterns show different ways to capture and use checkpoint UUIDs depending on your use case.

### Checkpoint before risky operations

This pattern keeps only the most recent checkpoint UUID, updating it at each prompt that starts a turn. If something goes wrong during processing, you can immediately rewind to the last safe state and break out of the loop.

Before running this example, replace `your_revert_condition` (Python) or `yourRevertCondition` (TypeScript) with your own check, such as error detection or a validation failure; the placeholder is not defined in the example.

```python Python theme={null}
import asyncio
from claude_agent_sdk import ClaudeSDKClient, ClaudeAgentOptions, UserMessage


async def main():
    options = ClaudeAgentOptions(
        enable_file_checkpointing=True,
        permission_mode="acceptEdits",
        extra_args={"replay-user-messages": None},
    )

    safe_checkpoint = None

    async with ClaudeSDKClient(options) as client:
        await client.query("Refactor the authentication module")

        async for message in client.receive_response():
            # Update checkpoint at each prompt you send; a tool result isn't one
            # This overwrites the previous checkpoint. Only keep the latest
            if (
                isinstance(message, UserMessage)
                and message.uuid
                and message.tool_use_result is None
                and message.parent_tool_use_id is None
            ):
                safe_checkpoint = message.uuid

            # Decide when to revert based on your own logic
            # For example: error detection, validation failure, or user input
            if your_revert_condition and safe_checkpoint:
                await client.rewind_files(safe_checkpoint)
                # Exit the loop after rewinding, files are restored
                break


asyncio.run(main())
```

```typescript TypeScript theme={null}
import { query } from "@anthropic-ai/claude-agent-sdk";

async function main() {
  const response = query({
    prompt: "Refactor the authentication module",
    options: {
      enableFileCheckpointing: true,
      permissionMode: "acceptEdits" as const,
      extraArgs: { "replay-user-messages": null }
    }
  });

  let safeCheckpoint: string | undefined;

  for await (const message of response) {
    // Update checkpoint at each prompt you send; a tool result isn't one
    // This overwrites the previous checkpoint. Only keep the latest
    if (message.type === "user" && "isReplay" in message && message.isReplay && message.uuid) {
      safeCheckpoint = message.uuid;
    }

    // Decide when to revert based on your own logic
    // For example: error detection, validation failure, or user input
    if (yourRevertCondition && safeCheckpoint) {
      await response.rewindFiles(safeCheckpoint);
      // Exit the loop after rewinding, files are restored
      break;
    }
  }
}

main();
```

### Multiple restore points

If Claude makes changes across several prompts, you might want to rewind to a specific point rather than all the way back. For example, if your first prompt refactors a file and your second adds tests, rewind to your second prompt's checkpoint to keep the refactor and undo the tests.

This pattern stores each checkpoint UUID in an array with metadata. After the session completes, you can rewind to any previous checkpoint:

```python Python theme={null}
import asyncio
from dataclasses import dataclass
from datetime import datetime
from claude_agent_sdk import (
    ClaudeSDKClient,
    ClaudeAgentOptions,
    UserMessage,
    ResultMessage,
)


# Store checkpoint metadata for better tracking
@dataclass
class Checkpoint:
    id: str
    description: str
    timestamp: datetime


async def main():
    options = ClaudeAgentOptions(
        enable_file_checkpointing=True,
        permission_mode="acceptEdits",
        extra_args={"replay-user-messages": None},
    )

    checkpoints = []
    session_id = None

    async with ClaudeSDKClient(options) as client:
        await client.query("Refactor the authentication module")

        async for message in client.receive_response():
            if (
                isinstance(message, UserMessage)
                and message.uuid
                and message.tool_use_result is None
                and message.parent_tool_use_id is None
            ):
                checkpoints.append(
                    Checkpoint(
                        id=message.uuid,
                        description=f"After turn {len(checkpoints) + 1}",
                        timestamp=datetime.now(),
                    )
                )
            if isinstance(message, ResultMessage) and not session_id:
                session_id = message.session_id

    # Later: rewind to any checkpoint by resuming the session
    if checkpoints and session_id:
        target = checkpoints[0]  # Pick any checkpoint
        async with ClaudeSDKClient(
            ClaudeAgentOptions(enable_file_checkpointing=True, resume=session_id)
        ) as client:
            await client.query("")  # Empty prompt to open the connection
            async for message in client.receive_response():
                await client.rewind_files(target.id)
                break
        print(f"Rewound to: {target.description}")


asyncio.run(main())
```

```typescript TypeScript theme={null}
import { query } from "@anthropic-ai/claude-agent-sdk";

// Store checkpoint metadata for better tracking
interface Checkpoint {
  id: string;
  description: string;
  timestamp: Date;
}

async function main() {
  const opts = {
    enableFileCheckpointing: true,
    permissionMode: "acceptEdits" as const,
    extraArgs: { "replay-user-messages": null }
  };

  const response = query({
    prompt: "Refactor the authentication module",
    options: opts
  });

  const checkpoints: Checkpoint[] = [];
  let sessionId: string | undefined;

  try {
    for await (const message of response) {
      if (message.type === "user" && "isReplay" in message && message.isReplay && message.uuid) {
        checkpoints.push({
          id: message.uuid,
          description: `After turn ${checkpoints.length + 1}`,
          timestamp: new Date()
        });
      }
      if ("session_id" in message && !sessionId) {
        sessionId = message.session_id;
      }
    }
  } catch (error) {
    // A single-shot query() throws after yielding an error result. If the
    // failure was an error result, sessionId and the checkpoints array were
    // already populated by the loop above; connection or process failures
    // yield no result message.
    console.error(`Session ended with an error: ${error}`);
  }

  // Later: rewind to any checkpoint by resuming the session
  if (checkpoints.length > 0 && sessionId) {
    const target = checkpoints[0]; // Pick any checkpoint
    const rewindQuery = query({
      prompt: "", // Empty prompt to open the connection
      options: { ...opts, resume: sessionId }
    });

    for await (const msg of rewindQuery) {
      await rewindQuery.rewindFiles(target.id);
      break;
    }
    console.log(`Rewound to: ${target.description}`);
  }
}

main();
```

## Try it out

This complete example creates a small utility file, has the agent add documentation comments, shows you the changes, then asks if you want to rewind.

Before you begin, make sure you have the [Claude Agent SDK installed](/docs/en/agent-sdk/quickstart).

**1. Create a test file**

Create a new file called `utils.py` (Python) or `utils.ts` (TypeScript) and paste the following code:

```python utils.py theme={null}
def add(a, b):
    return a + b


def subtract(a, b):
    return a - b


def multiply(a, b):
    return a * b


def divide(a, b):
    if b == 0:
        raise ValueError("Cannot divide by zero")
    return a / b
```

```typescript utils.ts theme={null}
export function add(a: number, b: number): number {
  return a + b;
}

export function subtract(a: number, b: number): number {
  return a - b;
}

export function multiply(a: number, b: number): number {
  return a * b;
}

export function divide(a: number, b: number): number {
  if (b === 0) {
    throw new Error("Cannot divide by zero");
  }
  return a / b;
}
```

**2. Run the interactive example**

Create a new file called `try_checkpointing.py` (Python) or `try_checkpointing.ts` (TypeScript) in the same directory as your utility file, and paste the following code.

This script asks Claude to add doc comments to your utility file, then gives you the option to rewind and restore the original.

```python try_checkpointing.py theme={null}
import asyncio
from claude_agent_sdk import (
    ClaudeSDKClient,
    ClaudeAgentOptions,
    UserMessage,
    ResultMessage,
)


async def main():
    # Configure the SDK with checkpointing enabled
    # - enable_file_checkpointing: Track file changes for rewinding
    # - permission_mode: Auto-accept file edits without prompting
    # - extra_args: Required to receive user message UUIDs in the stream
    options = ClaudeAgentOptions(
        enable_file_checkpointing=True,
        permission_mode="acceptEdits",
        extra_args={"replay-user-messages": None},
    )

    checkpoint_id = None  # Store the user message UUID for rewinding
    session_id = None  # Store the session ID for resuming

    print("Running agent to add doc comments to utils.py...\n")

    # Run the agent and capture checkpoint data from the response stream
    async with ClaudeSDKClient(options) as client:
        await client.query("Add doc comments to utils.py")

        async for message in client.receive_response():
            # Capture the first user message UUID - this is our restore point
            if isinstance(message, UserMessage) and message.uuid and not checkpoint_id:
                checkpoint_id = message.uuid
            # Capture the session ID so we can resume later
            if isinstance(message, ResultMessage):
                session_id = message.session_id

    print("Done! Open utils.py to see the added doc comments.\n")

    # Ask the user if they want to rewind the changes
    if checkpoint_id and session_id:
        response = input("Rewind to remove the doc comments? (y/n): ")

        if response.lower() == "y":
            # Resume the session with an empty prompt, then rewind
            async with ClaudeSDKClient(
                ClaudeAgentOptions(enable_file_checkpointing=True, resume=session_id)
            ) as client:
                await client.query("")  # Empty prompt opens the connection
                async for message in client.receive_response():
                    await client.rewind_files(checkpoint_id)  # Restore files
                    break

            print(
                "\n✓ File restored! Open utils.py to verify the doc comments are gone."
            )
        else:
            print("\nKept the modified file.")


asyncio.run(main())
```

```typescript try_checkpointing.ts theme={null}
import { query } from "@anthropic-ai/claude-agent-sdk";
import * as readline from "readline";

async function main() {
  // Configure the SDK with checkpointing enabled
  // - enableFileCheckpointing: Track file changes for rewinding
  // - permissionMode: Auto-accept file edits without prompting
  // - extraArgs: Required to receive user message UUIDs in the stream
  const opts = {
    enableFileCheckpointing: true,
    permissionMode: "acceptEdits" as const,
    extraArgs: { "replay-user-messages": null }
  };

  let sessionId: string | undefined; // Store the session ID for resuming
  let checkpointId: string | undefined; // Store the user message UUID for rewinding

  console.log("Running agent to add doc comments to utils.ts...\n");

  // Run the agent and capture checkpoint data from the response stream
  const response = query({
    prompt: "Add doc comments to utils.ts",
    options: opts
  });

  try {
    for await (const message of response) {
      // Capture the first user message UUID - this is our restore point
      if (message.type === "user" && message.uuid && !checkpointId) {
        checkpointId = message.uuid;
      }
      // Capture the session ID so we can resume later
      if ("session_id" in message) {
        sessionId = message.session_id;
      }
    }
  } catch (error) {
    // A single-shot query() throws after yielding an error result. If the
    // failure was an error result, checkpointId and sessionId were already
    // captured by the loop above; connection or process failures yield no
    // result message.
    console.error(`Session ended with an error: ${error}`);
  }

  console.log("Done! Open utils.ts to see the added doc comments.\n");

  // Ask the user if they want to rewind the changes
  if (checkpointId && sessionId) {
    const rl = readline.createInterface({
      input: process.stdin,
      output: process.stdout
    });

    const answer = await new Promise<string>((resolve) => {
      rl.question("Rewind to remove the doc comments? (y/n): ", resolve);
    });
    rl.close();

    if (answer.toLowerCase() === "y") {
      // Resume the session with an empty prompt, then rewind
      const rewindQuery = query({
        prompt: "", // Empty prompt opens the connection
        options: { ...opts, resume: sessionId }
      });

      for await (const msg of rewindQuery) {
        await rewindQuery.rewindFiles(checkpointId); // Restore files
        break;
      }

      console.log("\n✓ File restored! Open utils.ts to verify the doc comments are gone.");
    } else {
      console.log("\nKept the modified file.");
    }
  }
}

main();
```

**3. Run the example**

Run the script from the same directory as your utility file.

> [!TIP]
>
> Open your utility file (`utils.py` or `utils.ts`) in your IDE or editor before running the script. You'll see the file update in real-time as the agent adds doc comments, then revert back to the original when you choose to rewind.

> [tab] Python
>
> ```bash theme={null}
> python try_checkpointing.py
> ```

> [tab] TypeScript
>
> ```bash theme={null}
> npx tsx try_checkpointing.ts
> ```

You'll see the agent add doc comments, then a prompt asking if you want to rewind. If you choose yes, the file is restored to its original state.

## Limitations

File checkpointing has the following limitations:

| Limitation | Description |
| - | - |
| Bash command changes | Rewinding doesn't undo changes a Bash command made, except in files the main conversation had already edited with a tool such as Write or Edit |
| Subagent edits | Edits a [subagent](/docs/en/agent-sdk/subagents) applies aren't tracked, except a skill with `context: fork` running in the foreground. A rewind reverts them only in files the main conversation had already edited; use git to revert the rest |
| Same session | Checkpoints are tied to the session that created them |
| File content only | Creating, moving, or deleting directories is not undone by rewinding |
| Local files | Remote or network files are not tracked |

## Troubleshooting

### Checkpointing options not recognized

If `enableFileCheckpointing` or `rewindFiles()` isn't available, you may be on an older SDK version.

**Solution**: Update to the latest SDK version:

* **Python**: `pip install --upgrade claude-agent-sdk`
* **TypeScript**: `npm install @anthropic-ai/claude-agent-sdk@latest`

### User messages don't have UUIDs

If `message.uuid` is `undefined` or missing, you're not receiving checkpoint UUIDs.

**Cause**: The `replay-user-messages` option isn't set.

**Solution**: Add `extra_args={"replay-user-messages": None}` (Python) or `extraArgs: { 'replay-user-messages': null }` (TypeScript) to your options.

### "No file checkpoint found for this message" error

This error occurs when the checkpoint data doesn't exist for the specified user message UUID.

**Common causes**:

* File checkpointing was not enabled on the original session (`enable_file_checkpointing` or `enableFileCheckpointing` was not set to `true`)
* The session wasn't properly completed before attempting to resume and rewind
* The UUID came from a user message that carries a tool result, which isn't a checkpoint

**Solution**: Ensure `enable_file_checkpointing=True` (Python) or `enableFileCheckpointing: true` (TypeScript) was set on the original session, then use the pattern shown in the examples: capture the first user message UUID, complete the session fully, then resume with an empty prompt and call `rewindFiles()` once.

### "File rewinding is not enabled" error

This error occurs when you attempt a non-interactive rewind without checkpointing enabled: running bare `claude -p` with `--rewind-files`, or running an SDK session, including a resumed one, whose options don't enable checkpointing. The SDK sets the `CLAUDE_CODE_ENABLE_SDK_FILE_CHECKPOINTING` environment variable internally only when `enable_file_checkpointing` (Python) or `enableFileCheckpointing` (TypeScript) is enabled on the session performing the rewind; the bare CLI never sets it.

**Solution**: For the bare CLI, set the environment variable when running the command:

```bash theme={null}
CLAUDE_CODE_ENABLE_SDK_FILE_CHECKPOINTING=true claude -p --resume <session-id> --rewind-files <checkpoint-uuid>
```

For the SDK, set `enable_file_checkpointing=True` (Python) or `enableFileCheckpointing: true` (TypeScript) on the resumed session, as the examples on this page do.

### "ProcessTransport is not ready for writing" error

This error occurs when you call `rewindFiles()` or `rewind_files()` after you've finished iterating through the response. The connection to the CLI process closes when the loop completes.

**Solution**: Resume the session with an empty prompt, then call rewind on the new query. The lead example under [Implement checkpointing](#implement-checkpointing) shows the resume-and-rewind call in both languages, at the comment marked Step 3.

## Next steps

* **[Sessions](/docs/en/agent-sdk/sessions)**: learn how to resume sessions, which is required for rewinding after the stream completes. Covers session IDs, resuming conversations, and session forking.
* **[Permissions](/docs/en/agent-sdk/permissions)**: configure which tools Claude can use and how file modifications are approved. Useful if you want more control over when edits happen.
* **[TypeScript SDK reference](/docs/en/agent-sdk/typescript)**: complete API reference including all options for `query()` and the `rewindFiles()` method.
* **[Python SDK reference](/docs/en/agent-sdk/python)**: complete API reference including all options for `ClaudeAgentOptions` and the `rewind_files()` method.