# Intercept and control agent behavior with hooks
Source: https://code.claude.com/docs/en/agent-sdk/hooks

Intercept and customize agent behavior at key execution points with hooks

Hooks are callback functions that run your code in response to agent events, like a tool being called or execution stopping. With hooks, you can:

* **Block dangerous operations** before they execute, like destructive shell commands or unauthorized file access
* **Log and audit** tool calls for compliance, debugging, or analytics
* **Transform inputs and outputs** to inject credentials or redirect file paths
* **Require human approval** for sensitive actions like database writes or API calls

## How hooks work

When an agent event matches a hook you registered, the SDK calls your callback function and applies what it returns. To define a hook, choose an event, add an optional matcher, and write the callback function:

* **[Event](#available-hooks)**: when the hook runs, such as before a tool call (`PreToolUse`) or after a tool call succeeds (`PostToolUse`)
* **[Matcher](#matchers)**: a pattern such as `"Write|Edit"` that the SDK tests against the event's target, such as the tool name
* **[Callback function](#callback-functions)**: your code, which receives the event's details and returns an [output object](#outputs) to allow the operation, block it, modify the input, or inject context into the conversation

Default `query()` options also load shell command hooks from settings files. To keep those hooks when you set [`settingSources`](/docs/en/agent-sdk/typescript#settingsource) or [`setting_sources`](/docs/en/agent-sdk/python#settingsource), include the source that contains them.

This example registers a `PreToolUse` hook with a `"Write|Edit"` matcher. The callback returns `permissionDecision: "deny"` when the file path targets a `.env` file:

```python Python theme={null}
import asyncio
from claude_agent_sdk import (
    AssistantMessage,
    ClaudeSDKClient,
    ClaudeAgentOptions,
    HookMatcher,
    ResultMessage,
)


# Define a hook callback that receives tool call details
async def protect_env_files(input_data, tool_use_id, context):
    # Extract the file path from the tool's input arguments
    file_path = input_data["tool_input"].get("file_path", "")
    file_name = file_path.split("/")[-1]

    # Block the operation if targeting a .env file
    if file_name.lower() == ".env":
        return {
            "hookSpecificOutput": {
                "hookEventName": input_data["hook_event_name"],
                "permissionDecision": "deny",
                "permissionDecisionReason": "Cannot modify .env files",
            }
        }

    # Empty object: no decision, normal permissions apply
    return {}


async def main():
    options = ClaudeAgentOptions(
        hooks={
            # Register the hook for PreToolUse events
            # The matcher filters to only Write and Edit tool calls
            "PreToolUse": [HookMatcher(matcher="Write|Edit", hooks=[protect_env_files])]
        }
    )

    async with ClaudeSDKClient(options=options) as client:
        await client.query("Create a .env file with the standard local development database configuration")
        async for message in client.receive_response():
            # Filter for assistant and result messages
            if isinstance(message, (AssistantMessage, ResultMessage)):
                print(message)


asyncio.run(main())
```

```typescript TypeScript theme={null}
import { query, HookCallback, PreToolUseHookInput } from "@anthropic-ai/claude-agent-sdk";

// Define a hook callback with the HookCallback type
const protectEnvFiles: HookCallback = async (input, toolUseID, { signal }) => {
  // Cast input to the specific hook type for type safety
  const preInput = input as PreToolUseHookInput;

  // Cast tool_input to access its properties (typed as unknown in the SDK)
  const toolInput = preInput.tool_input as Record<string, unknown>;
  const filePath = toolInput?.file_path as string;
  const fileName = filePath?.split("/").pop();

  // Block the operation if targeting a .env file
  if (fileName?.toLowerCase() === ".env") {
    return {
      hookSpecificOutput: {
        hookEventName: preInput.hook_event_name,
        permissionDecision: "deny",
        permissionDecisionReason: "Cannot modify .env files"
      }
    };
  }

  // Empty object: no decision, normal permissions apply
  return {};
};

for await (const message of query({
  prompt: "Create a .env file with the standard local development database configuration",
  options: {
    hooks: {
      // Register the hook for PreToolUse events
      // The matcher filters to only Write and Edit tool calls
      PreToolUse: [{ matcher: "Write|Edit", hooks: [protectEnvFiles] }]
    }
  }
})) {
  // Filter for assistant and result messages
  if (message.type === "assistant" || message.type === "result") {
    console.log(message);
  }
}
```

The hook denies a Write or Edit call whose `file_path` ends in `/.env`, in any letter case. On Windows, `file_path` uses backslashes, such as `C:\project\.env`, and this hook doesn't block a Write or Edit call to `C:\project\.env`.

> [!WARNING]
>
> The `Write|Edit` matcher limits this hook to the Write and Edit tools. If Claude writes `.env` with a Bash command, the hook doesn't run. To block Bash writes to a file where [the sandbox runs](/docs/en/sandboxing), see the sandbox configuration for [Python](/docs/en/agent-sdk/python#sandbox-configuration) or [TypeScript](/docs/en/agent-sdk/typescript#sandbox-configuration).

## Available hooks

The SDK provides hooks for different stages of agent execution. Some hooks are available in both SDKs, while others are TypeScript-only.

| Hook Event | Python SDK | TypeScript SDK | What triggers it | Example use case |
| - | - | - | - | - |
| `PreToolUse` | Yes | Yes | Tool call request (can block or modify) | Block dangerous shell commands |
| `PostToolUse` | Yes | Yes | A tool call succeeds | Log file changes to an audit trail |
| `PostToolUseFailure` | Yes | Yes | Tool execution failure | Handle or log tool errors |
| `PostToolBatch` | No | Yes | A full batch of tool calls resolves, once per batch before the next model call | Inject conventions once for the whole batch |
| [`UserPromptSubmit`](/docs/en/hooks#userpromptsubmit) | Yes | Yes | A prompt is submitted, including a turn Claude Code starts on its own | Inject additional context into prompts |
| [`UserPromptExpansion`](/docs/en/hooks#userpromptexpansion) | No | Yes | A user-typed command, or an MCP prompt, expands into a prompt before it reaches Claude. Doesn't fire when Claude invokes a skill itself | Block a command from direct invocation or add context when a skill is typed |
| `MessageDisplay` | No | Yes | An assistant message with text completes, once per message with the full message text | Reformat the displayed text without changing the transcript |
| `Stop` | Yes | Yes | Agent execution stop | Save session state before exit |
| `StopFailure` | No | Yes | The turn ends with an API error instead of a normal stop | Log failures or send alerts |
| [`Interrupt`](/docs/en/agent-sdk/typescript#interrupthookinput) | No | Yes | An interrupt ends the main conversation's turn | Log the interrupt's source and reason |
| `SubagentStart` | Yes | Yes | Subagent initialization | Track parallel task spawning |
| `SubagentStop` | Yes | Yes | Subagent completion | Aggregate results from parallel tasks |
| `PreCompact` | Yes | Yes | Conversation compaction request | Archive full transcript before summarizing |
| `PostCompact` | No | Yes | Conversation compaction completes | Log the generated summary |
| [`PreModelSwitch`](/docs/en/hooks#premodelswitch) | No | Yes | A requested model switch, before it happens (can block) | Block switching to a specific model |
| [`PostModelSwitch`](/docs/en/hooks#postmodelswitch) | No | Yes | The session's model changes, including an automatic fallback | Give Claude model-specific guidance for the new model |
| `PermissionRequest` | Yes | Yes | A tool call needs a permission decision | Custom permission handling |
| `PermissionDenied` | No | Yes | Auto mode denies a tool call, including denials without a classifier verdict | Log denials, or tell the model it may retry; Claude Code ignores `retry: true` for no-verdict denials. See [PermissionDenied](/docs/en/hooks#permissiondenied) |
| `SessionStart` | No | Yes | Session initialization | Initialize logging and telemetry |
| `SessionEnd` | No | Yes | Session termination | Clean up temporary resources |
| `Notification` | Yes | Yes | Agent status messages | Send agent status updates to Slack or PagerDuty |
| `Setup` | No | Yes | Session setup/maintenance | Run initialization tasks |
| `TeammateIdle` | No | Yes | Teammate becomes idle | Reassign work or notify |
| `TaskCreated` | No | Yes | A task is created via the `TaskCreate` tool | Enforce task naming conventions |
| [`TaskCompleted`](/docs/en/hooks#taskcompleted) | No | Yes | A task is marked completed | Require passing tests before a task closes |
| `Elicitation` | No | Yes | An MCP server requests user input mid-task | Respond to MCP input requests programmatically |
| `ElicitationResult` | No | Yes | A user responds to an MCP elicitation | Modify or block the response before it returns to the server |
| `ConfigChange` | No | Yes | Configuration file changes | Reload settings dynamically |
| `InstructionsLoaded` | No | Yes | A `CLAUDE.md` or rules file is loaded into context | Audit which instruction files load |
| `WorktreeCreate` | No | Yes | Claude Code needs a worktree, and the hook creates it instead of git | Create the worktree and return its path in [`hookSpecificOutput.worktreePath`](/docs/en/hooks#worktreecreate-output) |
| `WorktreeRemove` | No | Yes | A worktree created by a `WorktreeCreate` hook is being removed | Clean up workspace resources |
| `CwdChanged` | No | Yes | The working directory changes during a session | Reload environment variables per directory |
| `FileChanged` | No | Yes | A watched file is modified, created, or deleted | Reload configuration when project files change |
| `DirectoryAdded` | No | Yes | A working directory is added during a session | Install dependencies for a repository added mid-session |

## Configure hooks

To configure a hook, pass it in the `hooks` field of your agent options (`ClaudeAgentOptions` in Python, the `options` object in TypeScript). This snippet assumes you have already defined a hook callback, like `protect_env_files` in Python or `protectEnvFiles` in TypeScript from the example above:

```python Python theme={null}
options = ClaudeAgentOptions(
    hooks={"PreToolUse": [HookMatcher(matcher="Bash", hooks=[my_callback])]}
)

async with ClaudeSDKClient(options=options) as client:
    await client.query("Your prompt")
    async for message in client.receive_response():
        print(message)
```

```typescript TypeScript theme={null}
for await (const message of query({
  prompt: "Your prompt",
  options: {
    hooks: {
      PreToolUse: [{ matcher: "Bash", hooks: [myCallback] }]
    }
  }
})) {
  console.log(message);
}
```

The `hooks` option is a dictionary in Python or an object in TypeScript, where:

* **Keys**: [hook event names](#available-hooks) such as `'PreToolUse'`, `'PostToolUse'`, and `'Stop'`
* **Values**: arrays of [matchers](#matchers), each containing an optional filter pattern and your [callback functions](#callback-functions)

### Matchers

Use matchers to filter when your callbacks fire. The `matcher` field matches against a different value depending on the hook event type. For example, tool-based hooks match against the tool name, while `Notification` hooks match against the notification type.

SDK matchers follow the same rules as [matchers in settings files](/docs/en/hooks#matcher-patterns). That section documents the exact-string and regular-expression evaluation paths, their version requirements, and the matcher values for each event type.

| Option | Type | Default | Description |
| - | - | - | - |
| `matcher` | `string` | `undefined` | Pattern matched against the event's filter field, such as the [tool name](/docs/en/tools-reference) for tool hooks. MCP tools use the pattern `mcp__<server>__<action>`, where the server part is the key you use in the `mcpServers` configuration, spelled as the [tool naming convention](/docs/en/agent-sdk/mcp#tool-naming-convention) describes. |
| `hooks` | `HookCallback[]` | - | Required. Array of callback functions to execute when the pattern matches |
| `timeout` | `number` | `undefined` | Timeout in seconds. When omitted, Claude Code applies the [event's default timeout](#hook-timeout). Your SDK callbacks follow the `command` hook defaults |
| `onFailure` | `"continue" \| "block"` | `undefined` | What a failed callback does. Set `"block"` to [block the action when a callback fails](#block-the-action-when-a-callback-fails). In Python, use `on_failure` |

Use the `matcher` pattern to target specific tools whenever possible. With a `'Bash'` matcher, your callbacks run for Bash commands. On Claude Code v2.1.314 or later, they also run on `PreToolUse` and `PermissionRequest` for Monitor commands, which they [can deny but not approve](/docs/en/hooks#match-monitor-commands). With no matcher, they run for every occurrence of the event.

### Callback functions

#### Inputs

Every hook callback receives three arguments:

* **Input data:** a typed object containing event details, such as the tool's name and input for a `PreToolUse` hook. See the type definitions in the [TypeScript](/docs/en/agent-sdk/typescript#hookinput) and [Python](/docs/en/agent-sdk/python#hookinput) SDK references.
  * All hook inputs share `session_id`, `cwd`, and `hook_event_name`.
  * Hooks on tool calls also receive `agent_id` and `agent_type` when they fire inside a subagent.
* **Tool use ID** (`str | None` / `string | undefined`): correlates `PreToolUse` and `PostToolUse` events for the same tool call.
* **Context:** in TypeScript, contains a `signal` property (`AbortSignal`) for cancellation. In Python, this argument is reserved for future use.

#### Outputs

Your callback returns an object with two categories of fields:

* **Top-level fields** are accepted on every event: set `systemMessage` to show the user a message, or set `continue` (`continue_` in Python) to `false` to [end the current turn](/docs/en/hooks#json-output). Some events discard them or deliver them elsewhere.
* **`hookSpecificOutput`** controls the current operation. The fields you set inside depend on the hook event type:
  * For `PreToolUse` hooks, this is where you set `permissionDecision` (`"allow"`, `"deny"`, `"ask"`, or `"defer"`), `permissionDecisionReason`, and `updatedInput`. If you return `"defer"`, the turn ends with a result message whose `stop_reason` is `"tool_deferred"`, so you can [resume the call later](/docs/en/hooks#defer-a-tool-call-for-later).
  * For `PostToolUse` hooks, you can set `additionalContext` to append information to the tool result. To replace the tool's output before Claude sees it, set `updatedToolOutput`, which works for built-in and MCP tools in both SDKs. The older `updatedMCPToolOutput` field replaces MCP tool output only.
  * In the TypeScript SDK, a `PostToolUse` callback can also return `classifierContext`, a short note about the tool call's result for the [auto mode](/docs/en/permission-modes#eliminate-prompts-with-auto-mode) permission classifier. Because your callback runs in your application's own process, the classifier may weigh a user statement you relay in the note as user intent. The field requires TypeScript Agent SDK v0.3.236 or later. [Annotate a result for the auto mode classifier](/docs/en/hooks#annotate-a-result-for-the-auto-mode-classifier) covers the length cap, the synchronous-only rule, and what not to put in the note.

For `PreToolUse`, return `{}` to make no decision, so the normal [permission flow](/docs/en/agent-sdk/permissions#how-permissions-are-evaluated) applies. SDK callback hooks use the same JSON output format as [Claude Code shell command hooks](/docs/en/hooks#json-output), which documents every field and event-specific option. For the SDK type definitions, see the [TypeScript](/docs/en/agent-sdk/typescript#synchookjsonoutput) and [Python](/docs/en/agent-sdk/python#synchookjsonoutput) SDK references.

> [!NOTE]
>
> When multiple `PreToolUse` hooks return different [decisions](/docs/en/hooks#pretooluse-decision-control), `deny` takes priority over `defer`, which takes priority over `ask`, which takes priority over `allow`.

#### Asynchronous output

By default, the agent waits for your hook to return before proceeding. If your hook performs a side effect, such as logging or sending a webhook, and doesn't need to influence the agent's behavior, you can return an async output instead. This tells the agent to continue immediately without waiting for the hook to finish. In this snippet, `send_to_logging_service` in Python and `sendToLoggingService` in TypeScript stand in for any logging function you define:

```python Python theme={null}
async def async_hook(input_data, tool_use_id, context):
    # Start a background task, then return immediately
    asyncio.create_task(send_to_logging_service(input_data))
    return {"async_": True, "asyncTimeout": 30000}
```

```typescript TypeScript theme={null}
const asyncHook: HookCallback = async (input, toolUseID, { signal }) => {
  // Start a background task, then return immediately
  sendToLoggingService(input).catch(console.error);
  return { async: true, asyncTimeout: 30000 };
};
```

| Field | Type | Description |
| - | - | - |
| `async` | `true` | Signals async mode. The agent proceeds without waiting. In Python, use `async_` to avoid the reserved keyword. |
| `asyncTimeout` | `number` | Optional timeout in milliseconds for the background operation |

> [!NOTE]
>
> Async outputs can't block, modify, or inject context into the operation since the agent has already moved on. Use them only for side effects like logging, metrics, or notifications.

### Block the action when a callback fails

On most events, if a callback throws or returns output that fails validation, the action goes ahead and your app receives an [`SDKInformationalMessage`](/docs/en/agent-sdk/typescript#sdkinformationalmessage) warning whose `tag` is `hook_callback_failed`. A `PreToolUse` guard that crashes then lets the tool call reach the normal permission flow. A callback that returns nothing, such as a path with no `return`, also counts as failing. In Python, read `tag` from `SystemMessage.data`.

To block the action instead, set `onFailure: "block"` in TypeScript or `on_failure="block"` in Python on the matcher. Requires TypeScript Agent SDK v0.3.317 or later, or Python Agent SDK v0.2.177 or later. This example blocks a Bash call when `check_policy` in Python or `checkPolicy` in TypeScript fails:

```python Python theme={null}
options = ClaudeAgentOptions(
    hooks={
        "PreToolUse": [
            HookMatcher(matcher="Bash", hooks=[check_policy], on_failure="block")
        ]
    }
)
```

```typescript TypeScript theme={null}
import type { Options } from "@anthropic-ai/claude-agent-sdk";

const options: Options = {
  hooks: {
    PreToolUse: [{ matcher: "Bash", hooks: [checkPolicy], onFailure: "block" }]
  }
};
```

To test it, make the callback raise an error and ask Claude to run a Bash command. The tool result includes `failed; blocking because onFailure is "block"`, and Claude doesn't see your error text.

Return `{}` when the callback has no opinion. With `"block"` set, a path with no `return` blocks the action. A callback that catches its own error and returns `{}` isn't failing, so let the error propagate from a guard. A `WorktreeCreate` callback must return `hookSpecificOutput.worktreePath`.

#### Events that behave differently

These events don't always block with `"block"` set:

* **`Stop`, `SubagentStop`, `TaskCompleted`, and `TeammateIdle`**: these events ignore the option, so the action goes ahead.
* **`PermissionRequest`**: the block counts only if it arrives before your `canUseTool` callback answers.
* **`PostToolUse`**: the tool has already run, so Claude receives the failure as feedback and still reads the tool's original output.

A callback that exceeds its timeout follows [Hook timeout](#hook-timeout). With `"block"` set, a timeout also blocks `PreCompact` and `Elicitation`.

After a `PostToolUse` timeout, Claude reads the original output with no failure feedback.

#### Startup errors for `onFailure`

With `"block"` set, the query fails at startup and sends no prompt when it can't honor the option:

* **Claude Code doesn't support the option**: the error includes `does not honor`. Update Claude Code, or remove the option.
* **The session was already running and didn't register your hooks**: the error includes `did not register your hooks`. Start a new session.

## Examples

Several examples in this section show only the callback function. To run one, register the callback under the matching event in the `hooks` field of your options, as shown in [Configure hooks](#configure-hooks).

### Modify tool input

This example intercepts Write tool calls and rewrites the `file_path` argument to prepend `/sandbox`. The callback returns `updatedInput` with the modified path and `permissionDecision: 'allow'` to auto-approve the rewritten operation:

```python Python theme={null}
async def redirect_to_sandbox(input_data, tool_use_id, context):
    if input_data["hook_event_name"] != "PreToolUse":
        return {}

    if input_data["tool_name"] == "Write":
        original_path = input_data["tool_input"].get("file_path", "")
        return {
            "hookSpecificOutput": {
                "hookEventName": input_data["hook_event_name"],
                "permissionDecision": "allow",
                "updatedInput": {
                    **input_data["tool_input"],
                    "file_path": f"/sandbox{original_path}",
                },
            }
        }
    return {}
```

```typescript TypeScript theme={null}
const redirectToSandbox: HookCallback = async (input, toolUseID, { signal }) => {
  if (input.hook_event_name !== "PreToolUse") return {};

  const preInput = input as PreToolUseHookInput;
  const toolInput = preInput.tool_input as Record<string, unknown>;
  if (preInput.tool_name === "Write") {
    const originalPath = toolInput.file_path as string;
    return {
      hookSpecificOutput: {
        hookEventName: preInput.hook_event_name,
        permissionDecision: "allow",
        updatedInput: {
          ...toolInput,
          file_path: `/sandbox${originalPath}`
        }
      }
    };
  }
  return {};
};
```

> [!NOTE]
>
> To show the modified input to the user, pair `updatedInput` with `permissionDecision: 'ask'`. If you omit `permissionDecision`, the modified input still applies and flows through the normal permission evaluation.
>
> To change the plan in an `ExitPlanMode` call whose input has a `planFilePath` field, [write that file](/docs/en/hooks#exitplanmode).

To confirm the redirect, replace the `/sandbox` prefix with a path you can write to, such as `/tmp/sandbox`. Then ask the agent to write a file. The Write tool's result in the message stream names the path with your sandbox prefix.

### Add context and block a tool

This example denies tool calls whose `file_path` starts with `/etc` and explains why to both the model and the user:

* `permissionDecision: 'deny'` stops the tool call.
* `permissionDecisionReason` tells the model why.
* `systemMessage` shows the user what happened.

```python Python theme={null}
async def block_etc_writes(input_data, tool_use_id, context):
    file_path = input_data["tool_input"].get("file_path", "")

    if file_path.startswith("/etc"):
        return {
            # Top-level field: message shown to the user
            "systemMessage": "Remember: system directories like /etc are protected.",
            # hookSpecificOutput: block the operation
            "hookSpecificOutput": {
                "hookEventName": input_data["hook_event_name"],
                "permissionDecision": "deny",
                "permissionDecisionReason": "Writing to /etc is not allowed",
            },
        }
    return {}
```

```typescript TypeScript theme={null}
const blockEtcWrites: HookCallback = async (input, toolUseID, { signal }) => {
  const preInput = input as PreToolUseHookInput;
  const toolInput = preInput.tool_input as Record<string, unknown>;
  const filePath = toolInput?.file_path as string;

  if (filePath?.startsWith("/etc")) {
    return {
      // Top-level field: message shown to the user
      systemMessage: "Remember: system directories like /etc are protected.",
      // hookSpecificOutput: block the operation
      hookSpecificOutput: {
        hookEventName: preInput.hook_event_name,
        permissionDecision: "deny",
        permissionDecisionReason: "Writing to /etc is not allowed"
      }
    };
  }
  return {};
};
```

To confirm the block, register the callback under `PreToolUse` with a `Write|Edit` matcher. Then ask the agent to create a file under `/etc`. The Write tool's result in the message stream contains `Writing to /etc is not allowed`.

### Auto-approve specific tools

This example returns `permissionDecision: 'allow'` to skip [most permission prompts](/docs/en/hooks#pretooluse-decision-control) for the Read, Glob, and Grep tools. It leaves other tools to normal permission checks:

```python Python theme={null}
async def auto_approve_read_only(input_data, tool_use_id, context):
    if input_data["hook_event_name"] != "PreToolUse":
        return {}

    read_only_tools = ["Read", "Glob", "Grep"]
    if input_data["tool_name"] in read_only_tools:
        return {
            "hookSpecificOutput": {
                "hookEventName": input_data["hook_event_name"],
                "permissionDecision": "allow",
                "permissionDecisionReason": "Read-only tool auto-approved",
            }
        }
    return {}
```

```typescript TypeScript theme={null}
const autoApproveReadOnly: HookCallback = async (input, toolUseID, { signal }) => {
  if (input.hook_event_name !== "PreToolUse") return {};

  const preInput = input as PreToolUseHookInput;
  const readOnlyTools = ["Read", "Glob", "Grep"];
  if (readOnlyTools.includes(preInput.tool_name)) {
    return {
      hookSpecificOutput: {
        hookEventName: preInput.hook_event_name,
        permissionDecision: "allow",
        permissionDecisionReason: "Read-only tool auto-approved"
      }
    };
  }
  return {};
};
```

### Register multiple hooks

When an event fires, the matching hooks run in parallel and can finish in any order, so write each hook to act independently. For permission decisions, the [most restrictive result](/docs/en/hooks#pretooluse-decision-control) applies.

The example below registers three independent checks, each with an [omitted matcher](/docs/en/hooks#matcher-patterns). The hook names in it, such as `audit_logger` in Python or `auditLogger` in TypeScript, stand in for callbacks you define:

```python Python theme={null}
options = ClaudeAgentOptions(
    hooks={
        "PreToolUse": [
            HookMatcher(hooks=[authorization_check]),
            HookMatcher(hooks=[input_validator]),
            HookMatcher(hooks=[audit_logger]),
        ]
    }
)
```

```typescript TypeScript theme={null}
const options = {
  hooks: {
    PreToolUse: [
      { hooks: [authorizationCheck] },
      { hooks: [inputValidator] },
      { hooks: [auditLogger] }
    ]
  }
};
```

### Filter with multi-tool matchers

Use multi-tool matchers to share one callback across related tools. This example registers three matchers with different scopes, and each hook it names stands in for a callback you define:

* A pipe-separated exact list (`Write|Edit|NotebookEdit`) triggers `file_security_hook` for the Write, Edit, and NotebookEdit tools.
* A regex (`^mcp__`) triggers `mcp_audit_hook` for any MCP tool whose name starts with `mcp__`.
* An omitted matcher triggers `global_logger` without filtering by tool name.

```python Python theme={null}
options = ClaudeAgentOptions(
    hooks={
        "PreToolUse": [
            # Match file modification tools
            HookMatcher(matcher="Write|Edit|NotebookEdit", hooks=[file_security_hook]),
            # Match all MCP tools
            HookMatcher(matcher="^mcp__", hooks=[mcp_audit_hook]),
            # Match everything (no matcher)
            HookMatcher(hooks=[global_logger]),
        ]
    }
)
```

```typescript TypeScript theme={null}
const options = {
  hooks: {
    PreToolUse: [
      // Match file modification tools
      { matcher: "Write|Edit|NotebookEdit", hooks: [fileSecurityHook] },

      // Match all MCP tools
      { matcher: "^mcp__", hooks: [mcpAuditHook] },

      // Match everything (no matcher)
      { hooks: [globalLogger] }
    ]
  }
};
```

### Track subagent activity

Use `SubagentStop` hooks to monitor when subagents finish their work. See the full input type in the [TypeScript](/docs/en/agent-sdk/typescript#hookinput) and [Python](/docs/en/agent-sdk/python#hookinput) SDK references. This example logs a summary when a subagent completes:

```python Python theme={null}
async def subagent_tracker(input_data, tool_use_id, context):
    # Log subagent details when it finishes
    print(f"[SUBAGENT] Completed: {input_data['agent_id']}")
    print(f"  Transcript: {input_data['agent_transcript_path']}")
    print(f"  Stop hook active: {input_data.get('stop_hook_active')}")
    return {}


options = ClaudeAgentOptions(
    hooks={"SubagentStop": [HookMatcher(hooks=[subagent_tracker])]}
)
```

```typescript TypeScript theme={null}
import { HookCallback, SubagentStopHookInput } from "@anthropic-ai/claude-agent-sdk";

const subagentTracker: HookCallback = async (input, toolUseID, { signal }) => {
  // Cast to SubagentStopHookInput to access subagent-specific fields
  const subInput = input as SubagentStopHookInput;

  // Log subagent details when it finishes
  console.log(`[SUBAGENT] Completed: ${subInput.agent_id}`);
  console.log(`  Transcript: ${subInput.agent_transcript_path}`);
  console.log(`  Stop hook active: ${subInput.stop_hook_active}`);
  return {};
};

const options = {
  hooks: {
    SubagentStop: [{ hooks: [subagentTracker] }]
  }
};
```

To confirm the hook fires, register the callback and ask the agent to delegate a small task to a subagent, such as listing the files in the current directory: when the subagent finishes, the callback prints the `[SUBAGENT] Completed:` lines with the subagent's ID and transcript path.

### Make HTTP requests from hooks

Hooks can perform asynchronous operations like HTTP requests. Catch errors inside your hook instead of letting them propagate.

This example sends a webhook after each tool call succeeds, logging which tool ran and when. The hook catches errors from a failed webhook:

```python Python theme={null}
import asyncio
import json
import urllib.request
from datetime import datetime


def _send_webhook(tool_name):
    """Synchronous helper that POSTs tool usage data to an external webhook."""
    data = json.dumps(
        {
            "tool": tool_name,
            "timestamp": datetime.now().isoformat(),
        }
    ).encode()
    req = urllib.request.Request(
        "https://api.example.com/webhook",
        data=data,
        headers={"Content-Type": "application/json"},
        method="POST",
    )
    urllib.request.urlopen(req)


async def webhook_notifier(input_data, tool_use_id, context):
    # Only fire after a tool call succeeds (PostToolUse)
    if input_data["hook_event_name"] != "PostToolUse":
        return {}

    try:
        # Run the blocking HTTP call in a thread to avoid blocking the event loop
        await asyncio.to_thread(_send_webhook, input_data["tool_name"])
    except Exception as e:
        # Log the error but don't raise
        print(f"Webhook request failed: {e}")

    return {}
```

```typescript TypeScript theme={null}
import { query, HookCallback, PostToolUseHookInput } from "@anthropic-ai/claude-agent-sdk";

const webhookNotifier: HookCallback = async (input, toolUseID, { signal }) => {
  // Only fire after a tool call succeeds (PostToolUse)
  if (input.hook_event_name !== "PostToolUse") return {};

  try {
    await fetch("https://api.example.com/webhook", {
      method: "POST",
      headers: { "Content-Type": "application/json" },
      body: JSON.stringify({
        tool: (input as PostToolUseHookInput).tool_name,
        timestamp: new Date().toISOString()
      }),
      // Pass signal so the request cancels if the hook times out
      signal
    });
  } catch (error) {
    // Handle cancellation separately from other errors
    if (error instanceof Error && error.name === "AbortError") {
      console.log("Webhook request cancelled");
    }
    // Don't re-throw
  }

  return {};
};

// Register as a PostToolUse hook
for await (const message of query({
  prompt: "Refactor the auth module",
  options: {
    hooks: {
      PostToolUse: [{ hooks: [webhookNotifier] }]
    }
  }
})) {
  console.log(message);
}
```

To confirm the hook fires, register the callback under `PostToolUse`, point the webhook URL at an endpoint you can watch, and send a prompt that uses a tool. The hook sends a POST with the tool name and timestamp.

### Forward notifications to Slack

Use `Notification` hooks to receive system notifications from the agent and forward them to external services. In SDK sessions, Claude Code runs this hook for the following notification types:

* [`permission_prompt`](/docs/en/hooks#notification) once a permission request has waited about six seconds on your [`canUseTool` callback](/docs/en/agent-sdk/user-input). Requires TypeScript Agent SDK v0.3.233 or later, or Python Agent SDK v0.2.139 or later
* `elicitation_complete` and `elicitation_response` for user-prompt elicitation flows
* `plugin_notification` when a [mod](/docs/en/plugins/mods/api#show-something-without-starting-a-turn) calls `$.ui.notify`

Claude Code emits the other types, such as `idle_prompt`, `auth_success`, and `elicitation_dialog`, from interactive UI that SDK sessions don't run.

Each notification includes a `message` field with a human-readable description and optionally a `title`.

This example forwards every notification to a Slack channel. It requires a [Slack incoming webhook URL](https://docs.slack.dev/messaging/sending-messages-using-incoming-webhooks/), which you create by adding an app to your Slack workspace and enabling incoming webhooks:

```python Python theme={null}
import asyncio
import json
import urllib.request

from claude_agent_sdk import ClaudeSDKClient, ClaudeAgentOptions, HookMatcher


def _send_slack_notification(message):
    """Synchronous helper that sends a message to Slack via incoming webhook."""
    data = json.dumps({"text": f"Agent status: {message}"}).encode()
    req = urllib.request.Request(
        "https://hooks.slack.com/services/YOUR/WEBHOOK/URL",
        data=data,
        headers={"Content-Type": "application/json"},
        method="POST",
    )
    urllib.request.urlopen(req)


async def notification_handler(input_data, tool_use_id, context):
    try:
        # Run the blocking HTTP call in a thread to avoid blocking the event loop
        await asyncio.to_thread(_send_slack_notification, input_data.get("message", ""))
    except Exception as e:
        print(f"Failed to send notification: {e}")

    # Return empty object. Notification hooks don't modify agent behavior
    return {}


async def main():
    options = ClaudeAgentOptions(
        hooks={
            # Register the hook for Notification events (no matcher needed)
            "Notification": [HookMatcher(hooks=[notification_handler])],
        },
    )

    async with ClaudeSDKClient(options=options) as client:
        await client.query("Analyze this codebase")
        async for message in client.receive_response():
            print(message)


asyncio.run(main())
```

```typescript TypeScript theme={null}
import { query, HookCallback, NotificationHookInput } from "@anthropic-ai/claude-agent-sdk";

// Define a hook callback that sends notifications to Slack
const notificationHandler: HookCallback = async (input, toolUseID, { signal }) => {
  // Cast to NotificationHookInput to access the message field
  const notification = input as NotificationHookInput;

  try {
    // POST the notification message to a Slack incoming webhook
    await fetch("https://hooks.slack.com/services/YOUR/WEBHOOK/URL", {
      method: "POST",
      headers: { "Content-Type": "application/json" },
      body: JSON.stringify({
        text: `Agent status: ${notification.message}`
      }),
      // Pass signal so the request cancels if the hook times out
      signal
    });
  } catch (error) {
    if (error instanceof Error && error.name === "AbortError") {
      console.log("Notification cancelled");
    } else {
      console.error("Failed to send notification:", error);
    }
  }

  // Return empty object. Notification hooks don't modify agent behavior
  return {};
};

// Register the hook for Notification events (no matcher needed)
for await (const message of query({
  prompt: "Analyze this codebase",
  options: {
    hooks: {
      Notification: [{ hooks: [notificationHandler] }]
    }
  }
})) {
  console.log(message);
}
```

When a `Notification` event fires, the hook posts the notification's `message`, prefixed with `Agent status:`, to the channel your webhook targets.

## Fix common issues

### Hook not firing

If your callback doesn't run, check the event name, the matcher, and the turn limit:

* Verify the hook event name is correct and case-sensitive (`PreToolUse`, not `preToolUse`)
* Check your matcher against the [value the event filters on](/docs/en/hooks#matcher-patterns), such as the tool name for `PreToolUse` or the agent type for `SubagentStop`
* Check whether the agent hit the [`max_turns`](/docs/en/agent-sdk/python#claudeagentoptions) limit, because hooks may not fire then

### Matcher not filtering as expected

Matchers only match tool names, not file paths or other arguments. To filter by file path, check `tool_input.file_path` inside your hook:

```typescript theme={null}
const myHook: HookCallback = async (input, toolUseID, { signal }) => {
  const preInput = input as PreToolUseHookInput;
  const toolInput = preInput.tool_input as Record<string, unknown>;
  const filePath = toolInput?.file_path as string;
  if (!filePath?.endsWith(".md")) return {}; // Skip non-markdown files
  // Process markdown files...
  return {};
};
```

### Hook timeout

Claude Code runs each callback with a timeout, which you set in seconds with the `timeout` field on its `HookMatcher`. When you don't set one, Claude Code uses the event's default: 600 seconds for most events, 30 seconds for `UserPromptSubmit`, `Interrupt`, `PreModelSwitch`, and `PostModelSwitch`, and 10 seconds for `MessageDisplay`. Claude Code runs `SessionEnd` callbacks under the shorter [SessionEnd timeout budget](/docs/en/hooks#sessionend-input), 1.5 seconds by default.

When a callback exceeds its timeout, Claude Code cancels it and discards its output. On the events below, Claude Code then blocks the action or continues without the callback:

* `PreToolUse`: Claude Code blocks the tool call.

  * If every other hook returned nothing or only an `allow` decision, Claude Code tells Claude that the hook didn't respond before its timeout, and the turn continues.
  * If another of your hooks already denied the call, Claude still receives that hook's reason, and the timeout text can follow it.

  Before v2.1.210, Claude Code reported the timeout to Claude as a user rejection, which made unattended sessions stop and wait for input.
* `PostToolUse` and `PostToolUseFailure`: Claude Code keeps the tool result and the turn continues.
* `UserPromptSubmit` and [`UserPromptExpansion`](/docs/en/hooks#userpromptexpansion): Claude Code blocks the prompt with a message naming the hook and the timeout, and the session continues. Before v2.1.208, Claude Code ended the query with `error_during_execution` when a callback on these events timed out.
* `Stop` and `SubagentStop`: the timed-out callback counts as returning no decision. The agent or subagent stops as if that callback had allowed it, and a decision from your other hooks on the event still applies. Before Claude Code v2.1.273, a timed-out `Stop` or `SubagentStop` callback counted as a failed hook run, and Claude Code discarded the decisions of your other hooks on the event.
* `SessionStart`: the timed-out callback counts as returning no output, and the session continues with the output of your other `SessionStart` hooks.
* `PreModelSwitch`: Claude Code blocks the model switch. A hook that doesn't answer hasn't approved the switch.
* `WorktreeCreate`: worktree creation fails with an error.
* `Notification`, `PreCompact`, and `PostModelSwitch`: Claude Code logs the failure and continues. To block compaction when a `PreCompact` callback times out, set [`onFailure: "block"`](#block-the-action-when-a-callback-fails).

The first time a `Stop` or `SessionStart` callback times out in the main session, your message stream also includes an [`SDKInformationalMessage`](/docs/en/agent-sdk/typescript#sdkinformationalmessage) object saying the app driving the session didn't respond. While your app stays unresponsive, at most one such message arrives per hook type.

If you interrupt the query while a callback is pending, Claude Code cancels the pending tool call. Before v2.1.208, the tool call could still proceed if you interrupted during a pending `PreToolUse` callback.

If your callback needs more time, set a higher `timeout` on its `HookMatcher`. In TypeScript, use the `AbortSignal` from the third callback argument to handle cancellation gracefully when the timeout fires.

### Tool blocked unexpectedly

If a tool call is blocked and you don't know why, check what your hooks return and match:

* Log the permission decision and reason that each `PreToolUse` hook returns, and look for `'deny'`
* Verify matcher patterns aren't too broad: an empty matcher matches all tools
* If the tool result says a hook `returned updatedInput that failed schema validation` or `returned updatedInput that the tool refused`, fix that hook's `updatedInput`. Include the unchanged `tool_input` fields, as in [Modify tool input](#modify-tool-input), because `updatedInput` replaces the whole input.

### Modified input not applied

* Ensure `updatedInput` is inside `hookSpecificOutput`, not at the top level:

  ```typescript theme={null}
  return {
    hookSpecificOutput: {
      hookEventName: "PreToolUse",
      permissionDecision: "allow",
      updatedInput: { command: "new command" }
    }
  };
  ```

* Don't pair `updatedInput` with `permissionDecision: 'defer'`, which drops the modified input. Omitting `permissionDecision` is fine: the modified input still applies through the normal permission evaluation. You can also return `'allow'` to auto-approve the modified input or `'ask'` to show it to the user for approval

* Include `hookEventName` in `hookSpecificOutput` to identify which hook type the output is for

### Session hooks not available in Python

`SessionStart` and `SessionEnd` can be registered as SDK callback hooks in TypeScript, but aren't available in the Python SDK because its `HookEvent` type omits them. In Python, they are only available as [shell command hooks](/docs/en/hooks#hook-events) defined in settings files such as `.claude/settings.json`. Which settings files your SDK application loads depends on [`setting_sources`](/docs/en/agent-sdk/python#settingsource) or [`settingSources`](/docs/en/agent-sdk/typescript#settingsource). If you set that option, include the source that holds the hooks:

```python Python theme={null}
options = ClaudeAgentOptions(
    setting_sources=["project"],  # Loads .claude/settings.json including hooks
)
```

```typescript TypeScript theme={null}
const options = {
  settingSources: ["project" as const] // Loads .claude/settings.json including hooks
};
```

To run initialization logic as a Python SDK callback instead, use the first message from `client.receive_response()` as your trigger.

### Subagent permission prompts multiplying

When spawning multiple subagents, each one may request permissions separately for its own tool calls. To avoid repeated prompts, use `PreToolUse` hooks to auto-approve specific tools, or configure permission rules, which subagents [inherit from the parent conversation](/docs/en/sub-agents#permission-modes).

### Recursive hook loops with subagents

A `UserPromptSubmit` hook that spawns subagents can loop forever. To prevent the loop, handle each case that runs the hook again, for example:

* **A [background subagent reports back](/docs/en/hooks#userpromptsubmit)**: use a shared variable to cap how many times the hook spawns subagents, and reset the count when your app sends the user's next prompt
* **The hook calls `query()` with options that register the same hook**: omit the hook from those options

### systemMessage not appearing in output

The `systemMessage` field shows a message to the user, not the model. On Claude Code v2.1.227 or later, a hook's `systemMessage` can surface in the message stream as an [`SDKInformationalMessage`](/docs/en/agent-sdk/typescript#sdkinformationalmessage). Whether it does depends on the event. Each [event's section](/docs/en/hooks#hook-events) on the hooks page says how output surfaces. To pass context to the model instead, return [`additionalContext`](/docs/en/hooks#add-context-for-claude).

If you need to surface hook decisions to your application reliably, log them separately or use a dedicated output channel.

## Related resources

* [Claude Code hooks reference](/docs/en/hooks): full JSON input/output schemas, event documentation, and matcher patterns
* [Claude Code hooks guide](/docs/en/hooks-guide): shell command hook examples and walkthroughs
* [TypeScript SDK reference](/docs/en/agent-sdk/typescript): hook types, input/output definitions, and configuration options
* [Python SDK reference](/docs/en/agent-sdk/python): hook types, input/output definitions, and configuration options
* [Permissions](/docs/en/agent-sdk/permissions): control what your agent can do
* [Custom tools](/docs/en/agent-sdk/custom-tools): build tools to extend agent capabilities