# Hosting the Agent SDK
Source: https://code.claude.com/docs/en/agent-sdk/hosting

Deploy the Agent SDK in production: subprocess architecture, session persistence, scaling, observability, and multi-tenant isolation for Docker, Kubernetes, and sandbox providers.

The Agent SDK spawns and supervises a `claude` CLI subprocess that owns a shell, a working directory, and session files on disk. Every running agent is a long-lived process tied to local state, which shapes how you allocate resources, persist sessions, and scale across tenants.

If you don't need to run the agent loop itself on your own infrastructure, consider [Managed Agents](https://platform.claude.com/docs/en/managed-agents/overview) instead. Anthropic hosts the agent loop, and your application sends events and receives streamed results through the client SDKs or the REST API. Tool execution runs in an Anthropic-managed cloud sandbox or a [self-hosted sandbox](https://platform.claude.com/docs/en/managed-agents/self-hosted-sandboxes) on your own infrastructure.

## The subprocess model

When your code calls `query()`, the SDK spawns a separate `claude` CLI process and talks to it over stdio.

![Request flow: client to your app, which spawns a claude CLI subprocess over stdio inside the container; the subprocess writes to local disk and calls api.anthropic.com over HTTPS](https://mintcdn.com/claude-code/gL7ZNMqlDOLl_1GR/images/agent-sdk/hosting-subprocess.svg?fit=max\&auto=format\&n=gL7ZNMqlDOLl_1GR\&q=85\&s=ac9b000f48e372c99ff216f6070c0d9f)

Running N concurrent sessions takes N subprocesses, each with its own process tree and transcript file. By default they all inherit your application's working directory.

When sessions need separate working directories, pass a distinct `cwd` in the options of each session's `query()` call:

```typescript TypeScript theme={null}
import { query } from "@anthropic-ai/claude-agent-sdk";

for await (const message of query({
  prompt: "Summarize the files in this directory",
  options: { cwd: "/work/session-a" },
})) {
  console.log(message);
}
```

```python Python theme={null}
import asyncio

from claude_agent_sdk import ClaudeAgentOptions, query


async def main():
    async for message in query(
        prompt="Summarize the files in this directory",
        options=ClaudeAgentOptions(cwd="/work/session-a"),
    ):
        print(message)


asyncio.run(main())
```

The TypeScript examples on this page use top-level `await`, so save them as `.mts` files or set `"type": "module"` in `package.json`.

### State that lives on local disk

Three kinds of agent state live on the container's filesystem by default. None of them survive a container restart, a scale-down, or a move to a different node.

| State | Default location |
| - | - |
| Session transcripts | `~/.claude/projects/`, or the `projects/` directory under `CLAUDE_CONFIG_DIR` if set |
| `CLAUDE.md` memory files | User tier: `~/.claude/CLAUDE.md`, or `CLAUDE.md` under `CLAUDE_CONFIG_DIR` if set. Project tier: the session's working directory |
| Working-directory artifacts | The session's working directory |

To persist transcripts across hosts, configure a [`SessionStore` adapter](/docs/en/agent-sdk/session-storage). Memory files and other working-directory artifacts need their own storage strategy, such as a mounted volume or an object-store sync.

For how sessions, resumption, and forking work at the API level, see [Sessions](/docs/en/agent-sdk/sessions).

## Choose a session pattern

Choose a session pattern by how long a container lives relative to the sessions it serves. For where the container runs, the [hosting cookbook](https://github.com/anthropics/claude-cookbooks/blob/main/claude_agent_sdk/07_Hosting_the_agent.ipynb) has [deployable code](https://github.com/anthropics/claude-cookbooks/tree/main/claude_agent_sdk/hosting) for local Docker, Modal, and Kubernetes.

### Ephemeral sessions

Create a container for each user task and destroy it when the task completes. Best for one-off tasks. The user may still interact with the AI while the task is completing, but once completed the container is destroyed.

Example workloads include bug investigation and fix, invoice and receipt extraction, document translation, and media transformation.

The container runs a one-shot entrypoint that reads the task from the `TASK_PROMPT` environment variable, calls the SDK, and exits.

```typescript TypeScript theme={null}
import { query } from "@anthropic-ai/claude-agent-sdk";

const prompt = process.env.TASK_PROMPT!;
for await (const message of query({ prompt, options: { maxTurns: 20 } })) {
  console.log(message);
}
```

```python Python theme={null}
import asyncio
import os

from claude_agent_sdk import ClaudeAgentOptions, query


async def main():
    async for message in query(
        prompt=os.environ["TASK_PROMPT"],
        options=ClaudeAgentOptions(max_turns=20),
    ):
        print(message)


asyncio.run(main())
```

The script prints each message as it arrives, including a result message whose `subtype` is `success` when the task completes within the turn limit. If the task hits the 20-turn limit instead, the result message's `subtype` is `error_max_turns` and the `query()` call raises an error after yielding it, so wrap the loop in a try block if the container needs to exit cleanly. See [Handle the result](/docs/en/agent-sdk/agent-loop#handle-the-result) for the error subtypes.

### Long-running sessions

Run persistent container instances, often hosting multiple SDK processes per container, to serve ongoing work. Best for agents that take autonomous action, serve content, or handle high-volume message streams.

Example workloads include an email agent that triages and responds to incoming mail, a site builder that hosts a per-user editable site through container ports, and a chat bot that handles continuous traffic from a platform like Slack.

The container exposes an HTTP or WebSocket endpoint and maps each active session to a long-lived query and the subprocess behind it. The calls that keep sessions open and warm differ between the SDKs:

* **TypeScript**: use [streaming input](/docs/en/agent-sdk/streaming-vs-single-mode#send-more-than-one-message-to-a-session) to add turns to an active session. Call [`startup()`](/docs/en/agent-sdk/typescript#startup) to pre-warm subprocesses ahead of incoming traffic. If you don't know a session's working directory until its first request arrives, pre-warm with [`prewarm()`](/docs/en/agent-sdk/typescript#prewarm) instead.
* **Python**: use [`ClaudeSDKClient`](/docs/en/agent-sdk/python#claudesdkclient) to hold a session open across turns.

### Hybrid sessions

Ephemeral containers that hydrate from a [`SessionStore`](/docs/en/agent-sdk/session-storage) on startup and persist updates back. Best for sessions that span many interactions but sit idle between them. The container spins down during idle periods and spins back up when the user returns.

Example workloads include a personal project manager with intermittent check-ins, deep research that pauses and resumes over hours, and a customer support agent that loads ticket history across interactions.

Tune your provider's idle timeout to how frequently you expect users to return. Shutting a container down without a `SessionStore` configured loses the transcript with it, so the store is required for this pattern, not optional.

The pattern hinges on resuming a session by ID with a shared store attached:

```typescript TypeScript theme={null}
import { query, type SessionStore } from "@anthropic-ai/claude-agent-sdk";

declare const userInput: string;
declare const sessionId: string;          // looked up from your database by user
declare const sessionStore: SessionStore; // an object store, key-value store, database, or your own adapter

for await (const message of query({
  prompt: userInput,
  options: { resume: sessionId, sessionStore },
})) {
  // ...
}
```

```python Python theme={null}
from claude_agent_sdk import query, ClaudeAgentOptions, SessionStore
import asyncio

user_input: str = ...
session_id: str = ...              # looked up from your database by user
session_store: SessionStore = ...  # an object store, key-value store, database, or your own adapter


async def main():
    async for message in query(
        prompt=user_input,
        options=ClaudeAgentOptions(
            resume=session_id,
            session_store=session_store,
        ),
    ):
        ...


asyncio.run(main())
```

### Multi-agent container

Run multiple SDK subprocesses inside one container. Best for agents that must collaborate closely, for example multi-agent simulations where the agents interact with each other in a shared environment.

Give each agent its own working directory so they do not overwrite each other's files, and isolate settings loading so per-agent `CLAUDE.md` files do not leak across agents. See [Multi-tenant isolation](#multi-tenant-isolation) for the specific options.

## Provision the container

### Container-based sandboxing

Run the SDK inside a sandboxed container for process isolation, resource limits, network control, and an ephemeral filesystem.

Questions to answer when choosing a provider:

* **Who runs the sandbox**: a sandbox-as-a-service provider operates the infrastructure for you, while self-hosted options give you software to run on your own.
* **Cold-start latency**: how long from "create a sandbox" to "ready to accept the first request." Ephemeral patterns need sub-second starts. Long-running patterns tolerate more.
* **Persistent storage**: whether the provider offers durable volumes or only ephemeral disk. The hybrid pattern needs durable storage somewhere, whether in the sandbox or alongside it.
* **Pricing model**: per-second, per-request, or flat hourly billing. Per-second pricing suits bursty ephemeral workloads. Hourly suits long-running sessions.
* **Networking**: support for custom egress rules, outbound proxies, and private VPC peering for regulated environments.

For self-hosted options such as Docker, gVisor, and Firecracker, and detailed isolation configuration, see [Isolation Technologies](/docs/en/agent-sdk/secure-deployment#isolation-technologies).

### Runtime dependencies

The container needs your SDK's language runtime:

* Python 3.10+ for the Python SDK, or Node.js 18.14+ for the TypeScript SDK
* Both the TypeScript and Python SDKs bundle a native Claude Code binary for most installs, and the spawned CLI needs no separate Node.js install. See the [quickstart's install note](/docs/en/agent-sdk/quickstart) for the installs that need a separate native Claude Code install.

The bundled binary is pinned to the SDK package version, so updating the SDK is how you update the CLI. Patch releases can include breaking changes, so review the [TypeScript](https://github.com/anthropics/claude-agent-sdk-typescript/blob/main/CHANGELOG.md) or [Python](https://github.com/anthropics/claude-agent-sdk-python/blob/main/CHANGELOG.md) changelog before each update.

### Resources

1 GiB RAM, 5 GiB disk, and 1 CPU per agent is a reasonable starting point for a freshly started instance. Memory usage grows with session length and tool activity, so size for the session lengths and concurrency you actually need rather than the idle baseline. See [Scaling and concurrency](#scaling-and-concurrency) for how to work out agents per host.

### Network

The SDK needs outbound HTTPS to `api.anthropic.com`, or to your provider's regional endpoint when running on Amazon Bedrock or Google Cloud's Agent Platform. If your agents use [MCP servers](/docs/en/agent-sdk/mcp) or external tools, they need outbound access to those endpoints as well. For production, route outbound traffic through an egress proxy that enforces domain allowlists, injects credentials, and logs requests. See [Secure Deployment](/docs/en/agent-sdk/secure-deployment) for the full pattern.

For inbound traffic, expose an HTTP or WebSocket port on the container. Your application handles client requests on that port and calls the SDK internally; the subprocess itself does not listen on the network.

## Handle production concerns

Work through these decisions before shipping a self-hosted agent.

### Session and state persistence

Default local disk is lost on restart, scale-down, or a move to a different node. For any session a user expects to resume, mirror the transcript to durable storage with a [`SessionStore` adapter](/docs/en/agent-sdk/session-storage). See [Reference implementations](/docs/en/agent-sdk/session-storage#reference-implementations) for example adapters for an object store, a key-value store, and a database, and a conformance suite for your own.

Three things to know about how `SessionStore` behaves:

* **Transcripts only**: `SessionStore` mirrors transcripts, not `CLAUDE.md` memory files or other working-directory artifacts. Mount a shared volume or sync those separately.
* **Mirror, not replacement**: the subprocess writes to local disk first, and the SDK forwards a copy of each batch to the store. A fresh session's local transcript outlives the run; a run resumed from the store deletes its local copy at the end, so the store holds the only durable copy. See [Dual-write architecture](/docs/en/agent-sdk/session-storage#dual-write-architecture).
* **`mirror_error` messages**: when the SDK can't deliver a batch to the store, it drops the batch, emits a `{ type: "system", subtype: "mirror_error" }` message, and continues the query. Alert on these if store durability matters. See [Mirror writes are best-effort](/docs/en/agent-sdk/session-storage#mirror-writes-are-best-effort) for the retry and timeout behavior.

### Observability

To see which tools ran, how long they took, and where a session stalled, set the OpenTelemetry environment variables at the container or orchestrator level. Your `query()` calls then export spans, metrics, and log events to your collector.

The example below enables OTLP export for all three signals. `CLAUDE_CODE_ENHANCED_TELEMETRY_BETA` is required only for traces; omit it if you export metrics and logs alone.

```bash title=".env" theme={null}
CLAUDE_CODE_ENABLE_TELEMETRY=1
CLAUDE_CODE_ENHANCED_TELEMETRY_BETA=1
OTEL_TRACES_EXPORTER=otlp
OTEL_METRICS_EXPORTER=otlp
OTEL_LOGS_EXPORTER=otlp
OTEL_EXPORTER_OTLP_PROTOCOL=http/protobuf
OTEL_EXPORTER_OTLP_ENDPOINT=http://collector.example.com:4318
```

Prompt text and tool inputs are not included in exports by default. See [Control sensitive data in exports](/docs/en/agent-sdk/observability#control-sensitive-data-in-exports) for the opt-in flags, and [Observability](/docs/en/agent-sdk/observability) for the full signal catalog.

### Auth and secrets

Three auth concerns matter at hosting time:

* **Anthropic API**: the subprocess reads `ANTHROPIC_API_KEY` from its environment. Supply it from your secret manager, or set `ANTHROPIC_BASE_URL` to route model calls through a proxy that injects the key outside the container. See [Credential management](/docs/en/agent-sdk/secure-deployment#credential-management) for the proxy pattern and [Setup in the SDK quickstart](/docs/en/agent-sdk/quickstart#setup) for supported authentication methods.
* **Inbound**: put authentication at a gateway in front of the agent container. The agent should receive pre-authenticated requests and should not be the component that validates user tokens.
* **Outbound tools**: keep tool credentials out of the agent environment. Route outbound calls through a proxy that injects API keys after the request leaves the container. The agent makes the call; the proxy adds the credential.

### Scaling and concurrency

Each session runs in its own subprocess, so concurrency on a host is bounded by how many subprocesses its RAM can hold.

Size each host with this formula:

```text theme={null}
agents per host = (host RAM - overhead) / (per-session RAM ceiling)
```

Measure the per-session ceiling by running a representative session to your target length under your expected tool load and recording peak RSS.

To scale long-running sessions across hosts, run a pool of containers behind a load balancer and pin each session to one container using consistent hashing on `sessionId`. A pinned session keeps hitting the same container, and therefore the same running subprocess, until it is evicted or the container restarts.

### Cost

Anthropic token cost typically dominates container infrastructure cost by an order of magnitude or more. A minimally provisioned container runs roughly \$0.05 per hour, while a single long agent session can spend dollars in tokens. See [Cost tracking](/docs/en/agent-sdk/cost-tracking) for per-session token accounting.

### Multi-tenant isolation

Default SDK behavior reads settings and `CLAUDE.md` memory files from the filesystem. In a shared container that serves multiple tenants, those files can leak one tenant's context into another tenant's session.

To isolate tenants inside a shared container, do the following:

* Pass `settingSources: []` in TypeScript or `setting_sources=[]` in Python to skip user, project, and local settings.
* Set `CLAUDE_CODE_DISABLE_AUTO_MEMORY=1` in `env`. [Auto memory](/docs/en/memory#auto-memory) at `~/.claude/projects/<project>/memory/` loads into the system prompt regardless of `settingSources`. See [What settingSources does not control](/docs/en/agent-sdk/claude-code-features#what-settingsources-does-not-control) for the other inputs that load unconditionally.
* Point `CLAUDE_CONFIG_DIR` at a per-tenant directory so tenants do not share the `~/.claude.json` global config. When each config directory serves one working directory and you don't pass a [`SessionStore`](/docs/en/agent-sdk/session-storage), you can also set [`CLAUDE_CODE_PROJECT_DIR_NAME`](/docs/en/sessions#name-the-project-directory-yourself) in `env` to keep the transcript paths under it short. Requires TypeScript Agent SDK v0.3.234 or later, or Python Agent SDK v0.2.140 or later.
* Use a per-tenant working directory. Pass `cwd` explicitly on every `query()` call.
* If you pass a `SessionStore`, give each tenant its own storage location, such as a separate key prefix in your adapter.
* Apply per-tenant egress rules at your proxy, such as distinct outbound IPs, credentials, or domain allowlists, so a compromised tenant cannot exfiltrate data via another tenant's outbound policy.

The example below applies the settings, auto memory, config directory, and working directory options together. Construct `tenantDir` and `configDir` so each tenant gets a path no other tenant can read. In TypeScript, `env` replaces the subprocess environment, so spread `...process.env` to keep inherited variables like `PATH` and `ANTHROPIC_API_KEY`. In Python, `env` is merged on top of the inherited environment.

```typescript TypeScript theme={null}
import { query } from "@anthropic-ai/claude-agent-sdk";

declare const prompt: string;
declare const tenantDir: string;
declare const configDir: string;

for await (const message of query({
  prompt,
  options: {
    cwd: tenantDir,
    settingSources: [],
    env: {
      ...process.env,
      CLAUDE_CONFIG_DIR: configDir,
      CLAUDE_CODE_DISABLE_AUTO_MEMORY: "1",
    },
  },
})) {
  // ...
}
```

```python Python theme={null}
from claude_agent_sdk import query, ClaudeAgentOptions
import asyncio

prompt: str = ...
tenant_dir: str = ...
config_dir: str = ...


async def main():
    async for message in query(
        prompt=prompt,
        options=ClaudeAgentOptions(
            cwd=tenant_dir,
            setting_sources=[],
            env={
                "CLAUDE_CONFIG_DIR": config_dir,
                "CLAUDE_CODE_DISABLE_AUTO_MEMORY": "1",
            },
        ),
    ):
        ...


asyncio.run(main())
```

#### When each tenant supplies its own API key

A session can run on one of your credentials instead of the tenant's API key. This can happen when the tenant's key is empty or whitespace-only, or when a credential such as `ANTHROPIC_AUTH_TOKEN` ranks higher in [authentication precedence](/docs/en/authentication#authentication-precedence). To guard against a session using your credentials, do the following:

* Refuse a blank key before you call `query()`.
* Set `ANTHROPIC_API_KEY` to the tenant's key in the `env` option. In TypeScript, set it after the `...process.env` spread.
* Keep your own credentials out of the container, including saved logins and credentials in [managed settings](/docs/en/managed-settings).
* Keep provider variables such as `CLAUDE_CODE_USE_BEDROCK` out of the container too, because they override even a valid tenant key.
* If a proxy adds your key to requests, turn that off for tenant sessions.

## Known limitations

Plan around these in your deployment design.

| Limitation | What to do |
| - | - |
| No top-level session timeout | Set `maxTurns` in TypeScript or `max_turns` in Python to bound how many [turns](/docs/en/agent-sdk/agent-loop#turns-and-messages) the agent takes before stopping. |
| Memory growth over long sessions | Cap session length or recycle subprocesses periodically. See [Scaling and concurrency](#scaling-and-concurrency). |
| Large parallel-subagent fanouts can hit rate limits | Break work into smaller batches rather than issuing one wide dispatch. |
| No per-subagent wall-clock deadline | Cap each [subagent](/docs/en/agent-sdk/subagents) with `maxTurns` in its `AgentDefinition`. `CLAUDE_ASYNC_AGENT_STALL_TIMEOUT_MS` sets a stall watchdog that fires when a subagent stops producing output; it isn't a total-runtime deadline. |

## Troubleshoot deployment failures

Use this section when an agent that works on your machine fails in a deployed service. Each item below names a failure and links the entry that covers it:

* **CLI not found at service start**: in Python, a container or service manager runs your application with a different `PATH` than your shell, so an install that works locally isn't visible to the process. In TypeScript, the image build skipped the SDK's optional dependencies, or `pathToClaudeCodeExecutable` points at a file that doesn't exist in the image. See [Claude Code not found](/docs/en/agent-sdk/troubleshooting#clinotfounderror-claude-code-not-found).
* **CLI present in the image but won't launch**: Claude Code can't start from a binary that doesn't match the container's architecture or libc, or from a file that lost its execute permission in the image build. See [Failed to start Claude Code](/docs/en/agent-sdk/troubleshooting#cliconnectionerror-failed-to-start-claude-code).
* **Claude Code process exits mid-run**: the error your application receives depends on the SDK language and on whether the CLI reported an error result first. The entries under [CLI process exit](/docs/en/agent-sdk/troubleshooting#cli-process-exit) cover each message.

## Next steps

* [Hosting cookbook](https://github.com/anthropics/claude-cookbooks/blob/main/claude_agent_sdk/07_Hosting_the_agent.ipynb): notebook walkthrough with [deployable code](https://github.com/anthropics/claude-cookbooks/tree/main/claude_agent_sdk/hosting) for Docker, Modal, and Kubernetes.
* [Session storage](/docs/en/agent-sdk/session-storage): persist transcripts across hosts with a `SessionStore` adapter.
* [Observability](/docs/en/agent-sdk/observability): export OTEL traces, metrics, and logs to your collector.
* [Secure deployment](/docs/en/agent-sdk/secure-deployment): network controls, credential management, and isolation hardening.
* [Cost tracking](/docs/en/agent-sdk/cost-tracking): per-session token and cost accounting.