# Connect to external tools with MCP
Source: https://code.claude.com/docs/en/agent-sdk/mcp

Configure MCP servers to extend your agent with external tools. Covers transport types, tool search for large tool sets, authentication, and error handling.

The [Model Context Protocol (MCP)](https://modelcontextprotocol.io/docs/getting-started/intro) is an open standard for connecting AI agents to external tools and data sources. With MCP, your agent can query databases, integrate with APIs like Slack and GitHub, and connect to other services without writing custom tool implementations.

MCP servers can run as local processes, connect over HTTP, or execute directly within your SDK application.

> [!NOTE]
>
> This page covers MCP configuration for the Agent SDK. To add MCP servers to the Claude Code CLI so they load in every project, see [MCP installation scopes](/docs/en/mcp#mcp-installation-scopes).

## Quickstart

This example connects to the [Claude Code documentation](https://code.claude.com/docs) MCP server using [HTTP transport](#http%2Fsse-servers) and uses [`allowedTools`](#allow-mcp-tools) with a wildcard to permit all tools from the server.

```typescript TypeScript theme={null}
import { query } from "@anthropic-ai/claude-agent-sdk";

for await (const message of query({
  prompt: "Use the docs MCP server to explain what hooks are in Claude Code",
  options: {
    mcpServers: {
      "claude-code-docs": {
        type: "http",
        url: "https://code.claude.com/docs/mcp"
      }
    },
    allowedTools: ["mcp__claude-code-docs__*"]
  }
})) {
  if (message.type === "result" && message.subtype === "success") {
    console.log(message.result);
  }
}
```

```python Python theme={null}
import asyncio
from claude_agent_sdk import query, ClaudeAgentOptions, ResultMessage


async def main():
    options = ClaudeAgentOptions(
        mcp_servers={
            "claude-code-docs": {
                "type": "http",
                "url": "https://code.claude.com/docs/mcp",
            }
        },
        allowed_tools=["mcp__claude-code-docs__*"],
    )

    async for message in query(
        prompt="Use the docs MCP server to explain what hooks are in Claude Code",
        options=options,
    ):
        if isinstance(message, ResultMessage) and message.subtype == "success":
            print(message.result)


asyncio.run(main())
```

The agent connects to the documentation server, searches for information about hooks, and returns the results.

## Add an MCP server

You can configure MCP servers in code when calling `query()`, or in a `.mcp.json` file loaded via [`settingSources`](#from-a-config-file).

### Add a server in code

Pass MCP servers directly in the `mcpServers` option. The example below starts a local filesystem MCP server. The path in `args` has to exist for the server to start.

Replace `/Users/me/projects` with your session's [working directory](/docs/en/agent-sdk/configuration#set-the-working-directory):

```typescript TypeScript theme={null}
import { query } from "@anthropic-ai/claude-agent-sdk";

for await (const message of query({
  prompt: "List files in my project",
  options: {
    mcpServers: {
      filesystem: {
        command: "npx",
        args: ["-y", "@modelcontextprotocol/server-filesystem", "/Users/me/projects"]
      }
    },
    allowedTools: ["mcp__filesystem__*"]
  }
})) {
  if (message.type === "result" && message.subtype === "success") {
    console.log(message.result);
  }
}
```

```python Python theme={null}
import asyncio
from claude_agent_sdk import query, ClaudeAgentOptions, ResultMessage


async def main():
    options = ClaudeAgentOptions(
        mcp_servers={
            "filesystem": {
                "command": "npx",
                "args": [
                    "-y",
                    "@modelcontextprotocol/server-filesystem",
                    "/Users/me/projects",
                ],
            }
        },
        allowed_tools=["mcp__filesystem__*"],
    )

    async for message in query(prompt="List files in my project", options=options):
        if isinstance(message, ResultMessage) and message.subtype == "success":
            print(message.result)


asyncio.run(main())
```

### Add a server from a config file

Create a `.mcp.json` file at your project root. The file is picked up when the `project` setting source is enabled, which it is for default `query()` options. If you set `settingSources` explicitly, include `"project"` for this file to load. Replace `/Users/me/projects` with a directory on your machine:

```json theme={null}
{
  "mcpServers": {
    "filesystem": {
      "command": "npx",
      "args": ["-y", "@modelcontextprotocol/server-filesystem", "/Users/me/projects"]
    }
  }
}
```

## Connection timing

Your MCP servers start connecting when the session starts, and the first turn waits for some of them so Claude can use their tools right away.

The following table shows how long the first turn waits for servers from `options.mcpServers`, plugins, and settings files:

| Server | How long the first turn waits |
| :- | :- |
| HTTP or SSE server with a [cached tool list](/docs/en/mcp#server-status-detail) | No wait. The first turn starts with the cached tools |
| Any other server that provides your [`permissionPromptToolName`](/docs/en/agent-sdk/typescript#options) tool | Up to the [`MCP_TIMEOUT`](/docs/en/env-vars) value, 30 seconds by default |
| Any other stdio, HTTP, or SSE server in `options.mcpServers` | Until the server connects or fails. The connection [times out](#connection-timeouts) after `MCP_TIMEOUT` |
| In-process [SDK server](#sdk-mcp-servers) in `options.mcpServers` | Until the server connects and lists its tools. Each connect attempt times out after `MCP_TIMEOUT` |
| Any other server from a plugin or a [settings file](#from-a-config-file) such as `.mcp.json`, when `options.mcpServers` has a stdio, HTTP, or SSE server | Up to `MCP_TIMEOUT` |
| Any other server from a plugin or a settings file, when you turn [tool search](/docs/en/agent-sdk/tool-search#configure-tool-search) off, your model lacks it, or you set `ANTHROPIC_BASE_URL` to a [gateway](/docs/en/mcp#tool-search-through-a-gateway) and leave `ENABLE_TOOL_SEARCH` unset | Up to 2 seconds |
| Any other server from a plugin or a settings file | Up to 2 seconds for a [named server](#named-servers) or one that sets [`alwaysLoad: true`](#make-startup-wait-for-servers), and no wait for other servers |

A server that's still connecting when the first turn starts shows a `pending` status in the [init message](#error-handling). It keeps connecting in the background, and Claude can [use the server's tools](/docs/en/mcp#tool-availability) once it connects.

### Named servers

You name a server by listing any of its tools, such as `mcp__github__list_issues` or `mcp__github__*`, in [`allowedTools`](#allow-mcp-tools) or in a `permissions.allow` rule in the `settings` option. An [`mcp_tool` hook](/docs/en/hooks#mcp-tool-hook-fields) also names the server it calls when you configure it on a prompt-submission, tool-use, permission, subagent, task, elicitation, or worktree event. Before v2.1.284, naming a server had no effect on the first-turn wait.

### Set the first-turn wait yourself

To lengthen or shorten the first-turn wait, set the `CLAUDE_CODE_MCP_STARTUP_WAIT_MS` environment variable in the [`env` option](/docs/en/agent-sdk/configuration#set-environment-variables), for example `CLAUDE_CODE_MCP_STARTUP_WAIT_MS: "5000"`. Requires Claude Code v2.1.274 or later.

The first turn then waits up to that many milliseconds for stdio, HTTP, and SSE servers that are still connecting, wherever you configured them. Set the variable to `0` to skip that wait.

Three waits apply whatever value you set, including `0`:

* **A `permissionPromptToolName` server**: up to `MCP_TIMEOUT`.
* **An in-process [SDK server](#sdk-mcp-servers)**: up to `MCP_TIMEOUT` per connect attempt.
* **A still-connecting [named server](#named-servers)**: at least up to 2 seconds, so a value below `2000` doesn't shorten its wait.

### Make startup wait for servers

Two settings make startup itself wait, before Claude Code sends the init message:

* **[`MCP_CONNECTION_NONBLOCKING`](/docs/en/env-vars) set to `0`**: startup waits for the whole connection batch, up to 5 seconds by default. Set [`MCP_CONNECT_TIMEOUT_MS`](/docs/en/env-vars), in milliseconds, to change that cap. Servers still pending at the cap keep connecting in the background.
* **`alwaysLoad: true` on a server's config**: startup waits up to the same cap for that server's tools, so the first turn has them at full schema, [exempt from tool search deferral](/docs/en/mcp#exempt-a-server-from-deferral). A remote server with a cached tool list supplies them without connecting or holding startup.

The init message reports each server's status as of the moment Claude Code sends it.

## Allow MCP tools

MCP tools require explicit permission before Claude can use them. Without permission, Claude will see that tools are available but won't be able to call them.

### Tool naming convention

MCP tools are named `mcp__<server-name>__<tool-name>`, where `<server-name>` is the name you register the server under, such as its key in `mcpServers`.

Characters in the server name such as `.` and spaces are replaced by `_`. This table shows the full name of a `list_issues` tool for two server keys:

| Key in `mcpServers` | Full tool name |
| :- | :- |
| `github` | `mcp__github__list_issues` |
| `my.server` | `mcp__my_server__list_issues` |

Use the full tool names in `allowedTools` and in [MCP permission rules](/docs/en/permissions#mcp). For a server that a [plugin](/docs/en/agent-sdk/plugins) provides, `<server-name>` takes the [plugin-scoped form](/docs/en/mcp#plugin-provided-mcp-servers) and starts with `plugin_`.

### Auto-approve with allowedTools

Use `allowedTools` to auto-approve specific MCP tools:

```typescript TypeScript hidelines={1,-1} theme={null}
const _ = {
  options: {
    mcpServers: {
      // your servers
    },
    allowedTools: [
      "mcp__github__*", // All tools from the github server
      "mcp__db__query", // Only the query tool from db server
      "mcp__slack__send_message" // Only send_message from slack server
    ]
  }
};
```

```python Python theme={null}
options = ClaudeAgentOptions(
    mcp_servers={
        # your servers
    },
    allowed_tools=[
        "mcp__github__*",  # All tools from the github server
        "mcp__db__query",  # Only the query tool from db server
        "mcp__slack__send_message",  # Only send_message from slack server
    ],
)
```

Wildcards (`*`) let you allow all tools from a server without listing each one individually.

> [!NOTE]
>
> **Prefer `allowedTools` over permission modes for MCP access.** `permissionMode: "acceptEdits"` does not auto-approve MCP tools (only file edits and filesystem Bash commands). `permissionMode: "bypassPermissions"` does auto-approve MCP tools but also disables most other safety prompts, which is broader than necessary; see [How permissions are evaluated](/docs/en/agent-sdk/permissions#how-permissions-are-evaluated) for the prompts that remain. A wildcard in `allowedTools` grants exactly the MCP server you want and nothing more. See [Permission modes](/docs/en/agent-sdk/permissions#permission-modes) for a full comparison.

### Discover available tools

To see what tools an MCP server provides, check the server's documentation or inspect the `tools` array in the `system` init message. MCP tool names start with `mcp__`.

Claude Code emits the init message after the [first-turn connection wait](#connection-timing) for servers passed in `options.mcpServers`. The `tools` array lists the `mcp__` tools of each server that has connected by then, plus those of servers with a [cached tool list](#connection-timing). Tools of any other server that hasn't connected are absent; see [Error handling](#error-handling) for reading each server's status.

This filter prints the MCP tool names:

```typescript TypeScript theme={null}
import { query } from "@anthropic-ai/claude-agent-sdk";

const options = {
  mcpServers: {
    // your servers
  },
};

for await (const message of query({ prompt: "...", options })) {
  if (message.type === "system" && message.subtype === "init") {
    const mcpTools = message.tools.filter((name) => name.startsWith("mcp__"));
    console.log("Available MCP tools:", mcpTools);
  }
}
```

```python Python theme={null}
import asyncio
from claude_agent_sdk import query, ClaudeAgentOptions, SystemMessage


async def main():
    options = ClaudeAgentOptions(
        mcp_servers={
            # your servers
        },
    )
    async for message in query(prompt="...", options=options):
        if isinstance(message, SystemMessage) and message.subtype == "init":
            mcp_tools = [t for t in message.data.get("tools", []) if t.startswith("mcp__")]
            print("Available MCP tools:", mcp_tools)


asyncio.run(main())
```

You can also ask Claude to list the tools available from a server.

## Transport types

MCP servers communicate with your agent using different transport protocols. Check the server's documentation to see which transport it supports:

* If the docs give you a **command to run** (like `npx @modelcontextprotocol/server-filesystem`), use stdio
* If the docs give you a **URL**, use HTTP or SSE
* If you're building your own tools in code, use an SDK MCP server

### stdio servers

Local processes that communicate via stdin/stdout. Use this for MCP servers you run on the same machine. For the `.mcp.json` form, use the same fields shown at [Add a server from a config file](#from-a-config-file). In code, pass the command and its arguments. Replace `/Users/me/projects` with a directory on your machine:

```typescript TypeScript hidelines={1,-1} theme={null}
const _ = {
  options: {
    mcpServers: {
      filesystem: {
        command: "npx",
        args: ["-y", "@modelcontextprotocol/server-filesystem", "/Users/me/projects"]
      }
    },
    allowedTools: ["mcp__filesystem__read_file", "mcp__filesystem__list_directory"]
  }
};
```

```python Python theme={null}
options = ClaudeAgentOptions(
    mcp_servers={
        "filesystem": {
            "command": "npx",
            "args": [
                "-y",
                "@modelcontextprotocol/server-filesystem",
                "/Users/me/projects",
            ],
        }
    },
    allowed_tools=["mcp__filesystem__read_file", "mcp__filesystem__list_directory"],
)
```

### HTTP/SSE servers

Use HTTP or SSE for cloud-hosted MCP servers and remote APIs. For the `.mcp.json` form, use the same fields as the example at [HTTP headers for remote servers](#http-headers-for-remote-servers), with `"type": "sse"` for an SSE server. In code, pass the server's URL:

```typescript TypeScript hidelines={1,-1} theme={null}
const _ = {
  options: {
    mcpServers: {
      "remote-api": {
        type: "sse",
        url: "https://api.example.com/mcp/sse",
        headers: {
          Authorization: `Bearer ${process.env.API_TOKEN}`
        }
      }
    },
    allowedTools: ["mcp__remote-api__*"]
  }
};
```

```python Python theme={null}
options = ClaudeAgentOptions(
    mcp_servers={
        "remote-api": {
            "type": "sse",
            "url": "https://api.example.com/mcp/sse",
            "headers": {"Authorization": f"Bearer {os.environ['API_TOKEN']}"},
        }
    },
    allowed_tools=["mcp__remote-api__*"],
)
```

For the streamable HTTP transport, use `"type": "http"` instead. In `.mcp.json` and other JSON config files, `"streamable-http"` is accepted as an alias for `"http"`. The SDKs' `McpHttpServerConfig` type declares only `"http"`, so use `"http"` for servers you pass in code.

### SDK MCP servers

Define custom tools directly in your application code instead of running a separate server process. See the [custom tools guide](/docs/en/agent-sdk/custom-tools) for implementation details.

An SDK MCP server registered by an [`initialize` control request](/docs/en/agent-sdk/typescript#sdkcontrolinitializeresponse) begins connecting as soon as Claude Code processes the request.

## MCP tool search

When you have many MCP tools configured, tool definitions can consume a significant portion of your context window. Tool search solves this by withholding tool definitions from context and loading only the ones Claude needs for each turn.

Tool search is enabled by default. See [Tool search](/docs/en/agent-sdk/tool-search) for configuration options, best practices, and using tool search with custom SDK tools.

## Authentication

Most MCP servers require authentication to access external services. Pass credentials through environment variables in the server configuration.

### Pass credentials via environment variables

Use the `env` field to pass API keys, tokens, and other credentials to the MCP server:

> [tab] In code
>
> ```typescript TypeScript hidelines={1,-1} theme={null}
> const _ = {
>   options: {
>     mcpServers: {
>       "api-server": {
>         command: "npx",
>         args: ["-y", "<MCP_SERVER_PACKAGE>"],
>         env: {
>           API_KEY: process.env.API_KEY
>         }
>       }
>     },
>     allowedTools: ["mcp__api-server__*"]
>   }
> };
> ```
>
> ```python Python theme={null}
> options = ClaudeAgentOptions(
>     mcp_servers={
>         "api-server": {
>             "command": "npx",
>             "args": ["-y", "<MCP_SERVER_PACKAGE>"],
>             "env": {"API_KEY": os.environ["API_KEY"]},
>         }
>     },
>     allowed_tools=["mcp__api-server__*"],
> )
> ```

> [tab] .mcp.json
>
> ```json theme={null}
> {
>   "mcpServers": {
>     "api-server": {
>       "command": "npx",
>       "args": ["-y", "<MCP_SERVER_PACKAGE>"],
>       "env": {
>         "API_KEY": "${API_KEY}"
>       }
>     }
>   }
> }
> ```
>
> The `${API_KEY}` syntax expands environment variables at runtime.

### HTTP headers for remote servers

For HTTP and SSE servers, pass authentication headers directly in the server configuration:

> [tab] In code
>
> ```typescript TypeScript hidelines={1,-1} theme={null}
> const _ = {
>   options: {
>     mcpServers: {
>       "secure-api": {
>         type: "http",
>         url: "https://api.example.com/mcp",
>         headers: {
>           Authorization: `Bearer ${process.env.API_TOKEN}`
>         }
>       }
>     },
>     allowedTools: ["mcp__secure-api__*"]
>   }
> };
> ```
>
> ```python Python theme={null}
> options = ClaudeAgentOptions(
>     mcp_servers={
>         "secure-api": {
>             "type": "http",
>             "url": "https://api.example.com/mcp",
>             "headers": {"Authorization": f"Bearer {os.environ['API_TOKEN']}"},
>         }
>     },
>     allowed_tools=["mcp__secure-api__*"],
> )
> ```

> [tab] .mcp.json
>
> ```json theme={null}
> {
>   "mcpServers": {
>     "secure-api": {
>       "type": "http",
>       "url": "https://api.example.com/mcp",
>       "headers": {
>         "Authorization": "Bearer ${API_TOKEN}"
>       }
>     }
>   }
> }
> ```
>
> The `${API_TOKEN}` syntax expands environment variables at runtime.

For a complete working example of a remote server authenticated with headers, see [List issues from a repository](#list-issues-from-a-repository).

### OAuth2 authentication

The [MCP specification supports OAuth 2.1](https://modelcontextprotocol.io/specification/2025-03-26/basic/authorization) for authorization. The SDK doesn't open a browser or run an interactive OAuth flow. When a configured server returns an authorization challenge and Claude Code has no token to send, the SDK reports the server as `needs-auth` or `failed`:

* **`needs-auth`**: Claude Code found no sign-in it can use for the server. Pass a token in `headers`, or [sign in from an interactive Claude Code session](/docs/en/mcp#authenticate-with-remote-mcp-servers) on the same machine before the run.
* **`failed`**, with an `error` in its [`McpServerStatus`](/docs/en/agent-sdk/typescript#mcpserverstatus) entry that starts with `Couldn't read the stored credentials` or `A request to MCP server`: Claude Code couldn't read its credential store. For what to do, see [Couldn't read the stored credentials for MCP server](/docs/en/errors#couldnt-read-the-stored-credentials-for-mcp-server). Before Claude Code v2.1.307, the status was `needs-auth` instead when a Mac's login keychain was locked.

In either case, the agent run continues without that server's tools. The `mcp_servers` array of the [system init message](/docs/en/agent-sdk/typescript#sdksystemmessage) may still show `pending` for that server when it's emitted. To confirm whether a server needs credentials, poll `mcpServerStatus()` in the TypeScript SDK or [`get_mcp_status()`](/docs/en/agent-sdk/python#methods) in Python.

To supply credentials, complete the OAuth flow in your own application and pass the resulting access token in the server's `headers`:

```typescript TypeScript theme={null}
// After completing OAuth flow in your app.
// Implement getAccessTokenFromOAuthFlow for your OAuth provider.
const accessToken = await getAccessTokenFromOAuthFlow();

const options = {
  mcpServers: {
    "oauth-api": {
      type: "http",
      url: "https://api.example.com/mcp",
      headers: {
        Authorization: `Bearer ${accessToken}`
      }
    }
  },
  allowedTools: ["mcp__oauth-api__*"]
};
```

```python Python theme={null}
# After completing OAuth flow in your app.
# Implement get_access_token_from_oauth_flow for your OAuth provider.
access_token = await get_access_token_from_oauth_flow()

options = ClaudeAgentOptions(
    mcp_servers={
        "oauth-api": {
            "type": "http",
            "url": "https://api.example.com/mcp",
            "headers": {"Authorization": f"Bearer {access_token}"},
        }
    },
    allowed_tools=["mcp__oauth-api__*"],
)
```

## Examples

### List issues from a repository

This example connects to the remote [GitHub MCP server](https://github.com/github/github-mcp-server) to list recent issues. The example includes debug logging to verify the MCP connection and tool calls.

Before running, create a [GitHub personal access token](https://github.com/settings/personal-access-tokens) with read access to the repositories you want to query and set it as an environment variable:

```bash theme={null}
export GITHUB_TOKEN=YOUR_GITHUB_PAT
```

```typescript TypeScript theme={null}
import { query } from "@anthropic-ai/claude-agent-sdk";

for await (const message of query({
  prompt: "List the 3 most recent issues in anthropics/claude-code",
  options: {
    mcpServers: {
      github: {
        type: "http",
        url: "https://api.githubcopilot.com/mcp/",
        headers: {
          Authorization: `Bearer ${process.env.GITHUB_TOKEN}`
        }
      }
    },
    allowedTools: ["mcp__github__list_issues"]
  }
})) {
  // Verify MCP server connected successfully
  if (message.type === "system" && message.subtype === "init") {
    console.log("MCP servers:", message.mcp_servers);
  }

  // Log when Claude calls an MCP tool
  if (message.type === "assistant") {
    for (const block of message.message.content) {
      if (block.type === "tool_use" && block.name.startsWith("mcp__")) {
        console.log("MCP tool called:", block.name);
      }
    }
  }

  // Print the final result
  if (message.type === "result" && message.subtype === "success") {
    console.log(message.result);
  }
}
```

```python Python theme={null}
import asyncio
import os
from claude_agent_sdk import (
    query,
    ClaudeAgentOptions,
    ResultMessage,
    SystemMessage,
    AssistantMessage,
)


async def main():
    options = ClaudeAgentOptions(
        mcp_servers={
            "github": {
                "type": "http",
                "url": "https://api.githubcopilot.com/mcp/",
                "headers": {"Authorization": f"Bearer {os.environ['GITHUB_TOKEN']}"},
            }
        },
        allowed_tools=["mcp__github__list_issues"],
    )

    async for message in query(
        prompt="List the 3 most recent issues in anthropics/claude-code",
        options=options,
    ):
        # Verify MCP server connected successfully
        if isinstance(message, SystemMessage) and message.subtype == "init":
            print("MCP servers:", message.data.get("mcp_servers"))

        # Log when Claude calls an MCP tool
        if isinstance(message, AssistantMessage):
            for block in message.content:
                if hasattr(block, "name") and block.name.startswith("mcp__"):
                    print("MCP tool called:", block.name)

        # Print the final result
        if isinstance(message, ResultMessage) and message.subtype == "success":
            print(message.result)


asyncio.run(main())
```

In the `MCP servers:` line, a `status` of `connected` for `github` confirms the token works. If Claude Code has a [cached tool list](#connection-timing) for the server, the status can read `pending` instead. If the status is `failed` or `needs-auth`, see [Error handling](#error-handling) before trusting the result, since Claude can fall back to built-in tools when the server is unavailable.

### Query a database

This example uses [DBHub](https://github.com/bytebase/dbhub) to query a Postgres database. The agent automatically discovers the database schema, writes the SQL query, and returns the results.

DBHub's `execute_sql` tool runs whatever SQL the agent emits, including writes, unless you restrict it. Setting `readonly = true` in the [DBHub configuration file](https://dbhub.ai/config/toml) makes DBHub reject `INSERT`, `UPDATE`, `DELETE`, and DDL statements, so the example cannot modify your data even if the agent emits a write. DBHub resolves `${DATABASE_URL}` from the process environment when it loads the config, so the connection string stays out of the file. Create this `dbhub.toml` next to your script:

```toml dbhub.toml theme={null}
[[sources]]
id = "production"
dsn = "${DATABASE_URL}"

[[tools]]
name = "execute_sql"
source = "production"
readonly = true
```

The script then points DBHub at the config file instead of passing a connection string directly. Before running, set the `DATABASE_URL` environment variable to your connection string. Replace the placeholder values with your own database details:

```bash theme={null}
export DATABASE_URL=postgresql://user:password@localhost:5432/mydb
```

```typescript TypeScript theme={null}
import { query } from "@anthropic-ai/claude-agent-sdk";

for await (const message of query({
  // Natural language query - Claude writes the SQL
  prompt: "How many users signed up last week? Break it down by day.",
  options: {
    mcpServers: {
      postgres: {
        command: "npx",
        // dbhub.toml sets readonly = true, so execute_sql rejects writes
        args: ["-y", "@bytebase/dbhub", "--config", "dbhub.toml"]
      }
    },
    allowedTools: ["mcp__postgres__execute_sql"]
  }
})) {
  if (message.type === "result" && message.subtype === "success") {
    console.log(message.result);
  }
}
```

```python Python theme={null}
import asyncio
from claude_agent_sdk import query, ClaudeAgentOptions, ResultMessage


async def main():
    options = ClaudeAgentOptions(
        mcp_servers={
            "postgres": {
                "command": "npx",
                # dbhub.toml sets readonly = true, so execute_sql rejects writes
                "args": [
                    "-y",
                    "@bytebase/dbhub",
                    "--config",
                    "dbhub.toml",
                ],
            }
        },
        allowed_tools=["mcp__postgres__execute_sql"],
    )

    # Natural language query - Claude writes the SQL
    async for message in query(
        prompt="How many users signed up last week? Break it down by day.",
        options=options,
    ):
        if isinstance(message, ResultMessage) and message.subtype == "success":
            print(message.result)


asyncio.run(main())
```

## Error handling

MCP servers can fail to connect for various reasons: the server process might not be installed, credentials might be invalid, or a remote server might be unreachable.

Claude Code emits a `system` message with subtype `init` at the start of each query. This message includes the connection status for each MCP server. The `status` field can be `"pending"`, `"connected"`, `"failed"`, `"needs-auth"`, or `"disabled"`. Claude Code emits the init message after the [first-turn connection wait](#connection-timing) for servers passed in `options.mcpServers`, so such a server that connected within the wait shows `"connected"`.

In the init message, don't treat `"pending"` as a failure on its own. It can mean any of these:

* The server hasn't connected yet. See [how long Claude Code waits for it before the first turn](#connection-timing)
* The server's tool list was [served from the cache](#connection-timing)
* The connection deadline expired. Such a server reports `"pending"` or `"failed"` depending on timing

Check for `"failed"` or `"needs-auth"` to detect servers that won't be usable:

```typescript TypeScript theme={null}
import { query } from "@anthropic-ai/claude-agent-sdk";

try {
  for await (const message of query({
    prompt: "Process data",
    options: {
      mcpServers: {
        // Replace dataServer with your server configuration
        "data-processor": dataServer
      }
    }
  })) {
    if (message.type === "system" && message.subtype === "init") {
      const unavailableServers = message.mcp_servers.filter(
        (s) => s.status === "failed" || s.status === "needs-auth"
      );

      if (unavailableServers.length > 0) {
        console.warn("Unavailable MCP servers:", unavailableServers);
      }
    }

    if (message.type === "result" && message.subtype === "error_during_execution") {
      console.error("Execution failed");
    }
  }
} catch (error) {
  // A single-shot query() throws after yielding an error result. If the
  // failure was an error result, the error subtype branch above has
  // already run; a failure to start or reach the Claude Code process
  // yields no result message. MCP servers that fail to connect don't
  // throw: use the status check above, and note that servers still
  // "pending" at init need a later status check.
  console.log(`Session ended with an error: ${error}`);
}
```

```python Python theme={null}
import asyncio
from claude_agent_sdk import query, ClaudeAgentOptions, SystemMessage, ResultMessage


async def main():
    # Replace data_server with your server configuration
    options = ClaudeAgentOptions(mcp_servers={"data-processor": data_server})

    try:
        async for message in query(prompt="Process data", options=options):
            if isinstance(message, SystemMessage) and message.subtype == "init":
                unavailable_servers = [
                    s
                    for s in message.data.get("mcp_servers", [])
                    if s.get("status") in ("failed", "needs-auth")
                ]

                if unavailable_servers:
                    print(f"Unavailable MCP servers: {unavailable_servers}")

            if (
                isinstance(message, ResultMessage)
                and message.subtype == "error_during_execution"
            ):
                print("Execution failed")
    except Exception as error:
        # A single-shot query() raises after yielding an error result. If the
        # failure was an error result, the error subtype branch above has
        # already run; a failure to start or reach the Claude Code process
        # yields no result message. MCP servers that fail to connect don't
        # raise: use the status check above, and note that servers still
        # "pending" at init need a later status check.
        print(f"Session ended with an error: {error}")


asyncio.run(main())
```

A remote server's status can also change after it reports `"connected"`. Claude Code moves the server back to `"pending"` while [reconnecting](/docs/en/mcp#automatic-reconnection). A later `mcpServerStatus()` call in TypeScript, or [`ClaudeSDKClient.get_mcp_status()`](/docs/en/agent-sdk/python#methods) in Python, can then report `"pending"` for a server you saw connected earlier, with no configuration change on your side.

After five reconnection attempts fail, the server reports `"failed"`, or `"needs-auth"` when it needs authorizing again. A `"failed"` HTTP or SSE server can still return to `"connected"` without a call from you, because Claude Code keeps [retrying in the background](/docs/en/mcp#mid-session-drops-of-a-remote-server) after a transient error. To retry manually, call [`reconnectMcpServer()`](/docs/en/agent-sdk/typescript#methods) in TypeScript or [`ClaudeSDKClient.reconnect_mcp_server()`](/docs/en/agent-sdk/python#methods) in Python.

## Troubleshooting

### Server shows "failed" status

Check the `init` message to see which servers failed to connect:

```typescript TypeScript theme={null}
if (message.type === "system" && message.subtype === "init") {
  for (const server of message.mcp_servers) {
    if (server.status === "failed") {
      console.error(`Server ${server.name} failed to connect`);
    }
  }
}
```

```python Python theme={null}
if isinstance(message, SystemMessage) and message.subtype == "init":
    for server in message.data.get("mcp_servers", []):
        if server.get("status") == "failed":
            print(f"Server {server['name']} failed to connect")
```

A `"pending"` status doesn't mean the server failed. See [Error handling](#error-handling) for the cases it covers at init. To get updated statuses later in the session, call the query's `mcpServerStatus()` method in the TypeScript SDK, or [`ClaudeSDKClient.get_mcp_status()`](/docs/en/agent-sdk/python#methods) in Python.

Common causes:

* **Missing environment variables**: Ensure required tokens and credentials are set. For stdio servers, check the `env` field matches what the server expects.
* **Server not installed**: For `npx` commands, verify the package exists and Node.js is in your PATH.
* **Invalid connection string**: For database servers, verify the connection string format and that the database is accessible.
* **Network issues**: For remote HTTP/SSE servers, check the URL is reachable and any firewalls allow the connection.

### Tools not being called

If Claude sees tools but doesn't use them, check that you've granted permission with `allowedTools`:

```typescript TypeScript hidelines={1,-1} theme={null}
const _ = {
  options: {
    mcpServers: {
      // your servers
    },
    allowedTools: ["mcp__servername__*"] // Auto-approve calls from this server
  }
};
```

```python Python theme={null}
options = ClaudeAgentOptions(
    mcp_servers={
        # your servers
    },
    allowed_tools=["mcp__servername__*"],  # Auto-approve calls from this server
)
```

### A tool is missing from an SDK MCP server

In the TypeScript SDK, when a tool's input schema can't be converted to JSON Schema, the server you created with [`createSdkMcpServer()`](/docs/en/agent-sdk/typescript#createsdkmcpserver) leaves that tool out when it lists its tools. The SDK emits a warning at that point. Under Node.js the warning is a process warning with code `CLAUDE_SDK_MCP_TOOL_SCHEMA_UNCONVERTIBLE`, and it starts with this text:

```text theme={null}
Tool "<name>" on SDK MCP server "<server>" was left out of the server's tool list, because its input schema cannot be converted to JSON Schema
```

The rest of the warning gives the conversion error's message when it has one, then says what to check and change.

Before TypeScript Agent SDK v0.3.286, one unconvertible schema made the server's whole tool listing fail without this warning, so none of that server's tools reached Claude.

### Connection timeouts

Connections to stdio, HTTP, and SSE servers in `options.mcpServers` time out after 30 seconds by default. To give a slow server longer to start, raise the limit with the [`MCP_TIMEOUT`](/docs/en/env-vars) environment variable, in milliseconds. For servers that need more startup time, also consider:

* Using a lighter-weight server if available
* Pre-warming the server before starting your agent
* Checking server logs for slow initialization causes

To change how long a running tool call may take, set the [`MCP_TOOL_TIMEOUT`](/docs/en/env-vars) environment variable. In TypeScript, you can set the tool-call limit for a single [SDK MCP server](#sdk-mcp-servers) by passing [`timeout` to `createSdkMcpServer()`](/docs/en/agent-sdk/typescript#createsdkmcpserver).

### Tool output exceeds maximum allowed tokens

The SDK applies the same MCP output limits as Claude Code. When a successful tool result with no image content is larger than 25,000 tokens, Claude Code saves the output to a file and replaces the tool result with an error message that names the file path, so the agent can read the output back in portions.

To change the token limit, set the [`MAX_MCP_OUTPUT_TOKENS`](/docs/en/env-vars) environment variable. Unless the tool declares `anthropic/maxResultSizeChars`, a successful text result longer than 50,000 characters is saved to a file regardless of the token limit. See [MCP output limits and warnings](/docs/en/mcp#mcp-output-limits-and-warnings) for the full behavior, including how a server declares that annotation.

## Related resources

* **[Custom tools guide](/docs/en/agent-sdk/custom-tools)**: Build your own MCP server that runs in-process with your SDK application
* **[Permissions](/docs/en/agent-sdk/permissions)**: Pre-approve MCP tools with `allowedTools` and deny them with `disallowedTools`
* **[TypeScript SDK reference](/docs/en/agent-sdk/typescript)**: Full API reference including MCP configuration options
* **[Python SDK reference](/docs/en/agent-sdk/python)**: Full API reference including MCP configuration options
* **[MCP server directory](https://github.com/modelcontextprotocol/servers)**: Browse available MCP servers for databases, APIs, and more