# Migrate to Claude Agent SDK
Source: https://code.claude.com/docs/en/agent-sdk/migration-guide

Guide for migrating the Claude Code TypeScript and Python SDKs to the Claude Agent SDK

## Overview

The Claude Code SDK has been renamed to the **Claude Agent SDK** and its documentation has been reorganized. This change reflects the SDK's broader capabilities for building AI agents beyond coding tasks.

Migrating from the OpenAI Agents SDK instead? The [OpenAI Agents SDK migration recipe](https://platform.claude.com/cookbook/claude-agent-sdk-04-migrating-from-openai-agents-sdk) maps each primitive onto the Claude Agent SDK through a single worked example.

## What's Changed

| Aspect | Old | New |
| :- | :- | :- |
| **Package Name (TS/JS)** | `@anthropic-ai/claude-code` | `@anthropic-ai/claude-agent-sdk` |
| **Python Package** | `claude-code-sdk` | `claude-agent-sdk` |
| **Documentation Location** | Claude Code docs | Claude Code docs → dedicated [Agent SDK](/docs/en/agent-sdk/overview) section |

## Migration Steps

### Migrate a TypeScript or JavaScript project

**1. Uninstall the old package:**

```bash theme={null}
npm uninstall @anthropic-ai/claude-code
```

**2. Install the new package:**

```bash theme={null}
npm install @anthropic-ai/claude-agent-sdk
```

**3. Update your imports:**

Change all imports from `@anthropic-ai/claude-code` to `@anthropic-ai/claude-agent-sdk`:

```typescript theme={null}
// Before
import { query, tool, createSdkMcpServer } from "@anthropic-ai/claude-code";

// After
import { query, tool, createSdkMcpServer } from "@anthropic-ai/claude-agent-sdk";
```

**4. Update package.json:**

If `@anthropic-ai/claude-code` is still listed in your `package.json`, replace it with `@anthropic-ai/claude-agent-sdk` and update the version range as well, for example from `"^0.0.42"` to `"^0.3.0"`.

**5. Review [breaking changes](#breaking-changes)**

Make any code changes needed to complete the migration.

### Migrate a Python project

**1. Uninstall the old package:**

```bash theme={null}
pip uninstall -y claude-code-sdk
```

If the old package isn't installed, pip prints `WARNING: Skipping claude-code-sdk as it is not installed.` That's expected and you can continue to the next step.

**2. Install the new package:**

```bash theme={null}
pip install claude-agent-sdk
```

If `claude-code-sdk` is listed in your `requirements.txt` or `pyproject.toml`, replace it with `claude-agent-sdk`.

**3. Update your imports:**

Change all imports from `claude_code_sdk` to `claude_agent_sdk`:

```python theme={null}
# Before
from claude_code_sdk import query, ClaudeCodeOptions

# After
from claude_agent_sdk import query, ClaudeAgentOptions
```

**4. Review [breaking changes](#breaking-changes)**

Make any code changes needed to complete the migration.

## Breaking changes

> [!WARNING]
>
> To improve isolation and explicit configuration, Claude Agent SDK v0.1.0 introduces breaking changes for users migrating from Claude Code SDK.

### Python: ClaudeCodeOptions renamed to ClaudeAgentOptions

**What changed:** The Python SDK type `ClaudeCodeOptions` has been renamed to `ClaudeAgentOptions`.

**Migration:**

```python theme={null}
# BEFORE (claude-code-sdk)
from claude_code_sdk import query, ClaudeCodeOptions

options = ClaudeCodeOptions(model="claude-opus-4-7", permission_mode="acceptEdits")

# AFTER (claude-agent-sdk)
from claude_agent_sdk import query, ClaudeAgentOptions

options = ClaudeAgentOptions(model="claude-opus-4-7", permission_mode="acceptEdits")
```

### System prompt no longer default

**What changed:** The SDK no longer uses Claude Code's system prompt by default.

**Migration:**

```typescript TypeScript theme={null}
import { query } from "@anthropic-ai/claude-agent-sdk";

// BEFORE (v0.0.x) - Used Claude Code's system prompt by default
const before = query({ prompt: "Hello" });

// AFTER (v0.1.0) - Uses minimal system prompt by default
// To get the old behavior, explicitly request Claude Code's preset:
const presetResult = query({
  prompt: "Hello",
  options: {
    systemPrompt: { type: "preset", preset: "claude_code" }
  }
});

// Or use a custom system prompt:
const customResult = query({
  prompt: "Hello",
  options: {
    systemPrompt: "You are a helpful coding assistant"
  }
});
```

```python Python theme={null}
from claude_agent_sdk import query, ClaudeAgentOptions
import asyncio


async def main():
    # BEFORE (v0.0.x) - Used Claude Code's system prompt by default
    async for message in query(prompt="Hello"):
        print(message)

    # AFTER (v0.1.0) - Uses minimal system prompt by default
    # To get the old behavior, explicitly request Claude Code's preset:
    async for message in query(
        prompt="Hello",
        options=ClaudeAgentOptions(
            system_prompt={"type": "preset", "preset": "claude_code"}  # Use the preset
        ),
    ):
        print(message)

    # Or use a custom system prompt:
    async for message in query(
        prompt="Hello",
        options=ClaudeAgentOptions(system_prompt="You are a helpful coding assistant"),
    ):
        print(message)


asyncio.run(main())
```

### Settings sources default

This default was briefly changed in v0.1.0 to load no filesystem settings and then reverted, so no migration action is needed.

**Current behavior:** Omitting `settingSources` on `query()` loads user, project, and local filesystem settings, matching the CLI. This includes `~/.claude/settings.json`, `.claude/settings.json`, `.claude/settings.local.json`, CLAUDE.md files, and custom commands.

To run isolated from filesystem settings, pass `settingSources: []`, or `setting_sources=[]` in Python. See [Control filesystem settings with settingSources](/docs/en/agent-sdk/claude-code-features#control-filesystem-settings-with-settingsources) for what each source loads.

Isolation is especially important for CI/CD pipelines, deployed applications, test environments, and multi-tenant systems where local customizations should not leak in.

> [!NOTE]
>
> Python SDK 0.1.59 and earlier treated an empty list the same as omitting the option, so upgrade before relying on `setting_sources=[]`. See [What settingSources does not control](/docs/en/agent-sdk/claude-code-features#what-settingsources-does-not-control) for inputs that are read even when `settingSources` is `[]`.

## Next Steps

* Explore the [Agent SDK Overview](/docs/en/agent-sdk/overview) to learn about available features
* Check out the [TypeScript SDK Reference](/docs/en/agent-sdk/typescript) for detailed API documentation
* Review the [Python SDK Reference](/docs/en/agent-sdk/python) for Python-specific documentation
* Learn about [Custom Tools](/docs/en/agent-sdk/custom-tools) and [MCP Integration](/docs/en/agent-sdk/mcp)