# Modifying system prompts
Source: https://code.claude.com/docs/en/agent-sdk/modifying-system-prompts

Choose between the `claude_code` preset and a custom system prompt, and customize behavior with CLAUDE.md, output styles, append, or a fully custom prompt.

System prompts define Claude's behavior, capabilities, and response style. Start from the `claude_code` preset for CLI or IDE-like coding tools where a human watches and steers the work. Write your own prompt for agents with a different surface, identity, or permission model.

## How system prompts work

A system prompt is the initial instruction set that shapes how Claude behaves throughout a conversation. The Agent SDK has three starting points for it:

* **Minimal default**: when you don't set `systemPrompt` in TypeScript or `system_prompt` in Python, the SDK uses a minimal prompt that covers tool calling but omits the rest of the `claude_code` preset's content, including its security and safety instructions. This differs from `claude -p`, which uses the Claude Code system prompt by default. If you're migrating from the CLI and want matching behavior, set the `claude_code` preset.
* **`claude_code` preset**: the system prompt that the Claude Code CLI uses, with tool usage instructions and security and safety instructions. Set `systemPrompt: { type: "preset", preset: "claude_code" }` in TypeScript or `system_prompt={"type": "preset", "preset": "claude_code"}` in Python, optionally with `append` to add your own instructions on the end.
* **Custom string**: a prompt you write yourself. The SDK sends only what you provide.

### Decide on a starting point

The deciding factor is how closely your agent resembles Claude Code: a coding agent operating in a repository, with a human watching streaming output and steering the work. The further your product is from that, the more you'll want to write your own prompt.

| You're building | Use | What you get |
| :- | :- | :- |
| A CLI or IDE-like coding tool where a human watches and steers, and Claude Code's defaults are what you want | `claude_code` preset | The Claude Code prompt, including tool guidance and safety rules |
| The same kind of tool, plus product-specific rules like coding standards, output format, or domain context | `claude_code` preset with `append` | Everything above, with your instructions added after the preset. Nothing is removed, so this is the lowest-risk customization |
| An agent with a different surface, identity, or permission model, or a non-coding agent | Custom prompt string | Only what you write. You take responsibility for replacing the tool guidance and safety instructions your agent still needs |
| A thin tool-calling loop with no agent persona, where you supply all behavior in the user prompt | No `systemPrompt` option | The minimal default: tool-calling support and nothing else |

"Different from Claude Code" usually means one of the following:

* **Different surface**: the output isn't read in a terminal by the person who triggered it. Chat UIs, structured-output consumers, and non-coding automation each need a prompt that matches how their output is rendered and reviewed. Unattended coding automation, like a CI job that fixes lint errors or reviews diffs, still fits the preset because the work itself is what the preset is written for.
* **Different identity**: the agent shouldn't present itself as Claude Code. A support bot, a data-analysis assistant, or any domain-specific agent needs its own name, scope, and persona.
* **Different permission model**: the agent runs autonomously without a human approving each step, or operates on a narrow set of resources. Claude Code's prompt assumes a human is in the loop with access to a full toolset.
* **Non-coding tasks**: most of Claude Code's prompt is coding guidance. For research, content, or operations agents, that guidance competes with the instructions you actually need.

The [comparison table](#compare-the-four-approaches) shows what each customization method preserves.

## Customize agent behavior

`append` and a custom prompt string each change the system prompt directly, and an output style changes the instructions Claude Code gives Claude for every response. CLAUDE.md takes a different path: the SDK reads it and injects its content into the conversation as project context, so it shapes behavior alongside whichever system prompt you choose. [Skills](/docs/en/agent-sdk/skills), [hooks](/docs/en/agent-sdk/hooks), and [permissions](/docs/en/agent-sdk/permissions) also shape behavior outside the system prompt and are covered on their own pages.

### CLAUDE.md files for project-level instructions

CLAUDE.md files give Claude persistent project context and instructions. The SDK injects their content into the conversation and leaves the system prompt untouched, so they work with any system prompt configuration. For what to put in CLAUDE.md, where to place it, and how to write effective instructions, see [When to add to CLAUDE.md](/docs/en/memory#when-to-add-to-claude-md) and the rest of [How Claude remembers your project](/docs/en/memory). This section covers what's specific to the SDK: how CLAUDE.md loads.

The SDK reads CLAUDE.md when the matching setting source is enabled: `'project'` loads `CLAUDE.md` or `.claude/CLAUDE.md` from the working directory, and `'user'` loads `~/.claude/CLAUDE.md`. Default `query()` options enable both sources, so CLAUDE.md loads automatically. If you set `settingSources` in TypeScript or `setting_sources` in Python explicitly, include the sources you need. CLAUDE.md loading is controlled by setting sources, not by the `claude_code` preset.

#### Load CLAUDE.md with the SDK

To load CLAUDE.md, set `settingSources` to include the level where you keep your CLAUDE.md. The example below loads a project-level CLAUDE.md alongside the `claude_code` preset, so Claude has both the coding-agent prompt and your project's conventions:

```typescript TypeScript theme={null}
import { query } from "@anthropic-ai/claude-agent-sdk";

const messages = [];

for await (const message of query({
  prompt: "Add a new React component for user profiles",
  options: {
    systemPrompt: {
      type: "preset",
      preset: "claude_code" // Use Claude Code's system prompt
    },
    settingSources: ["project"] // Loads CLAUDE.md from project
  }
})) {
  messages.push(message);
}

// Now Claude has access to your project guidelines from CLAUDE.md
```

```python Python theme={null}
import asyncio

from claude_agent_sdk import query, ClaudeAgentOptions

messages = []


async def main():
    async for message in query(
        prompt="Add a new React component for user profiles",
        options=ClaudeAgentOptions(
            system_prompt={
                "type": "preset",
                "preset": "claude_code",  # Use Claude Code's system prompt
            },
            setting_sources=["project"],  # Loads CLAUDE.md from project
        ),
    ):
        messages.append(message)


asyncio.run(main())

# Now Claude has access to your project guidelines from CLAUDE.md
```

When you run either example, the SDK streams messages as Claude works: a system init message, assistant messages, user messages carrying tool results, and a final result message with the session outcome.

CLAUDE.md is persistent across all sessions in a project, shared with your team through git, and discovered automatically without code changes. It is not loaded if you pass an empty `settingSources` array.

### Output styles for persistent configurations

Output styles are saved sets of instructions that change Claude's role, tone, and output format. They're stored as markdown files and can be reused across sessions and projects.

#### Create an output style

An output style is a markdown file with [frontmatter](/docs/en/output-styles#frontmatter) for metadata, followed by the prompt content. Save it to `~/.claude/output-styles/` for a user-level style available in every project, or `.claude/output-styles/` in your repository for a project-level style you can commit and share with your team.

A custom output style leaves the `claude_code` preset's software engineering instructions out and uses your own. To keep them and layer your instructions on top, set `keep-coding-instructions: true` in the frontmatter. Those instructions are only in Claude Code's full system prompt, so the setting has no effect in a session on the shorter system prompt; set [`CLAUDE_CODE_SIMPLE_SYSTEM_PROMPT`](/docs/en/env-vars#variables) to `0` to select the full prompt on any model. Keep them when your agent is still doing software engineering work. Leave them out when you're replacing the role entirely.

The example below defines a code-review persona that keeps the coding instructions, since reviewing code still benefits from Claude Code's security and code-quality guidance. Save it as `~/.claude/output-styles/code-reviewer.md` to make it available across projects:

```markdown ~/.claude/output-styles/code-reviewer.md theme={null}
---
name: Code Reviewer
description: Thorough code review assistant
keep-coding-instructions: true
---

You are an expert code reviewer.

For every code submission:
1. Check for bugs and security issues
2. Evaluate performance
3. Suggest improvements
4. Rate code quality (1-10)
```

#### Activate an output style

Once created, activate output styles via:

* **CLI**: run `/output-style <style>`, for example `/output-style concise`, or run `/config` and select one. The `/output-style` command requires Claude Code v2.1.269 or later.
* **Settings**: set `outputStyle` in `.claude/settings.local.json`
* **TypeScript SDK**: set `outputStyle` inside the inline `settings` object passed to `query()`, or point `settings` at a settings file that sets it. `outputStyle` is not a top-level `Options` field:

  ```typescript theme={null}
  const options = { settings: { outputStyle: "Explanatory" } };
  ```

In the Python SDK, set `outputStyle` through the `settings` option, which takes a JSON string such as `'{"outputStyle": "Explanatory"}'` or a path to a settings file that sets it.

**Note for SDK users:** Output styles are loaded when you include `settingSources: ['user']` or `settingSources: ['project']` (TypeScript) / `setting_sources=["user"]` or `setting_sources=["project"]` (Python) in your options.

### Append to the `claude_code` preset

You can use the Claude Code preset with an `append` property to add your custom instructions while preserving all built-in functionality.

```typescript TypeScript theme={null}
import { query } from "@anthropic-ai/claude-agent-sdk";

const messages = [];

for await (const message of query({
  prompt: "Help me write a Python function to calculate fibonacci numbers",
  options: {
    systemPrompt: {
      type: "preset",
      preset: "claude_code",
      append: "Always include detailed docstrings and type hints in Python code."
    }
  }
})) {
  messages.push(message);
  if (message.type === "assistant") {
    console.log(message.message.content);
  }
}
```

```python Python theme={null}
import asyncio

from claude_agent_sdk import query, ClaudeAgentOptions, AssistantMessage

messages = []


async def main():
    async for message in query(
        prompt="Help me write a Python function to calculate fibonacci numbers",
        options=ClaudeAgentOptions(
            system_prompt={
                "type": "preset",
                "preset": "claude_code",
                "append": "Always include detailed docstrings and type hints in Python code.",
            }
        ),
    ):
        messages.append(message)
        if isinstance(message, AssistantMessage):
            print(message.content)


asyncio.run(main())
```

#### Improve prompt caching across users and machines

By default, two sessions that use the same `claude_code` preset and `append` text still can't share a prompt cache entry when their auto memory locations differ. The preset embeds that location in the system prompt ahead of your `append` text. The location defaults to an absolute path under `~/.claude/projects/` named for the repository's path on disk, so it differs across users, machines, and checkouts.

CLAUDE.md content and environment details such as the working directory, platform, shell, and OS version don't affect the system prompt cache, because Claude Code delivers them in the conversation, not the system prompt.

To make the system prompt identical across sessions, set `excludeDynamicSections: true` in TypeScript or `"exclude_dynamic_sections": True` in Python. The per-user context moves into the first user message, leaving only the static preset and your `append` text in the system prompt so identical configurations share a cache entry across users and machines.

> [!NOTE]
>
> `excludeDynamicSections` requires `@anthropic-ai/claude-agent-sdk` v0.2.98 or later, or `claude-agent-sdk` v0.1.58 or later for Python. Set it on the preset object form only. The SDK ignores it when you pass a custom prompt instead of the preset; to keep a custom prompt's instructions cached in the TypeScript SDK, see [Cache the static part of a custom prompt](#cache-the-static-part-of-a-custom-prompt).

The following example pairs a shared `append` block with `excludeDynamicSections` so a fleet of agents can reuse the same cached system prompt:

```typescript TypeScript theme={null}
import { query } from "@anthropic-ai/claude-agent-sdk";

for await (const message of query({
  prompt: "Triage the open issues in this repo",
  options: {
    systemPrompt: {
      type: "preset",
      preset: "claude_code",
      append: "You operate Acme's internal triage workflow. Label issues by component and severity.",
      excludeDynamicSections: true
    }
  }
})) {
  // ...
}
```

```python Python theme={null}
import asyncio

from claude_agent_sdk import query, ClaudeAgentOptions


async def main():
    async for message in query(
        prompt="Triage the open issues in this repo",
        options=ClaudeAgentOptions(
            system_prompt={
                "type": "preset",
                "preset": "claude_code",
                "append": "You operate Acme's internal triage workflow. Label issues by component and severity.",
                "exclude_dynamic_sections": True,
            },
        ),
    ):
        ...


asyncio.run(main())
```

**Tradeoffs:** the text that moves out of the system prompt still reaches Claude, but in a user message. That text is at least the auto memory directory's location, and often the whole auto memory section. Instructions in a user message carry marginally less weight than the same text in the system prompt, so Claude may follow its auto memory guidance less consistently. Enable this option when cross-session cache reuse matters more than that.

For the equivalent flag in non-interactive CLI mode, see [`--exclude-dynamic-system-prompt-sections`](/docs/en/cli-reference#cli-flags).

### Custom system prompts

You can provide a custom string as `systemPrompt` to replace the default entirely with your own instructions.

```typescript TypeScript theme={null}
import { query } from "@anthropic-ai/claude-agent-sdk";

const customPrompt = `You are a Python coding specialist.
Follow these guidelines:
- Write clean, well-documented code
- Use type hints for all functions
- Include comprehensive docstrings
- Prefer functional programming patterns when appropriate
- Always explain your code choices`;

const messages = [];

for await (const message of query({
  prompt: "Create a data processing pipeline",
  options: {
    systemPrompt: customPrompt
  }
})) {
  messages.push(message);
  if (message.type === "assistant") {
    console.log(message.message.content);
  }
}
```

```python Python theme={null}
import asyncio

from claude_agent_sdk import query, ClaudeAgentOptions, AssistantMessage

custom_prompt = """You are a Python coding specialist.
Follow these guidelines:
- Write clean, well-documented code
- Use type hints for all functions
- Include comprehensive docstrings
- Prefer functional programming patterns when appropriate
- Always explain your code choices"""

messages = []


async def main():
    async for message in query(
        prompt="Create a data processing pipeline",
        options=ClaudeAgentOptions(system_prompt=custom_prompt),
    ):
        messages.append(message)
        if isinstance(message, AssistantMessage):
            print(message.content)


asyncio.run(main())
```

In Python, load a large custom prompt from a file with `system_prompt={"type": "file", "path": "..."}` instead of passing it as a string. The Python SDK passes a string prompt as one command-line argument to the CLI subprocess, so a prompt that exceeds the OS argument-length limit fails at process spawn before any API request is sent. On Linux the error is `Argument list too long`. See [`SystemPromptFile`](/docs/en/agent-sdk/python#systempromptfile) for the platform thresholds and the Windows behavior.

#### Cache the static part of a custom prompt

In the TypeScript SDK, you can pass a custom prompt as an array of strings instead of one string, with the `SYSTEM_PROMPT_DYNAMIC_BOUNDARY` marker between the static part and the rest. Use this when your prompt combines instructions that are the same on every request with context that changes per request, such as the customer or ticket the agent is handling. When you pass both parts as one string, a change to the per-request part changes the whole system prompt, so the static instructions miss the cache too. The array form isn't available in the Python SDK; [`ClaudeAgentOptions`](/docs/en/agent-sdk/python#claudeagentoptions) lists the forms `system_prompt` accepts.

> [!NOTE]
>
> Outside the Claude API and [Claude Platform on AWS](/docs/en/claude-platform-on-aws), such as on Amazon Bedrock or an [LLM gateway](/docs/en/llm-gateway-connect), splitting the prompt requires Claude Code v2.1.334 or later. You also need v2.1.334 or later when pre-release capabilities are off, such as after you set [`CLAUDE_CODE_DISABLE_EXPERIMENTAL_BETAS=1`](/docs/en/llm-gateway-protocol#disable-pre-release-capabilities). The TypeScript Agent SDK bundles Claude Code v2.1.334 or later from v0.3.334.

To split the prompt, import `SYSTEM_PROMPT_DYNAMIC_BOUNDARY` from `@anthropic-ai/claude-agent-sdk` and pass it as its own array element between the static part and the per-request part. The SDK sends the strings before the marker as one text block and the strings after it as a second block, each with its own cache breakpoint.

In the example below, a support agent loads its triage instructions from a file and receives details about one ticket on each request:

```typescript TypeScript theme={null}
import { readFile } from "node:fs/promises";
import { query, SYSTEM_PROMPT_DYNAMIC_BOUNDARY } from "@anthropic-ai/claude-agent-sdk";

// Identical on every request
const instructions = await readFile("triage-instructions.md", "utf8");
// Different on every request
const ticketContext = "Customer plan: Enterprise. Other open tickets from this customer: 3.";

for await (const message of query({
  prompt: "Triage ticket 4821",
  options: {
    systemPrompt: [instructions, SYSTEM_PROMPT_DYNAMIC_BOUNDARY, ticketContext]
  }
})) {
  // ...
}
```

[Track cache tokens](/docs/en/agent-sdk/cost-tracking#track-cache-tokens) describes the `cache_creation_input_tokens` and `cache_read_input_tokens` fields on each result message.

The SDK assembles the blocks from the array as follows:

* The SDK joins the strings on each side of the marker with a blank line between them and removes the marker itself, so the marker text doesn't reach Claude.
* If you include the marker more than once, the first one is the split and the SDK removes the others.
* If you leave the marker out, the SDK joins all the strings into one block, the same as passing one string.

With the CLI's [`--system-prompt` or `--system-prompt-file` flags](/docs/en/cli-reference#system-prompt-flags), the prompt is one string, so there is no array to carry the marker. Include a line containing only `__SYSTEM_PROMPT_DYNAMIC_BOUNDARY__` between the static and per-request parts instead. Claude Code splits the prompt at the first such line into the same two blocks and removes that line. Requires Claude Code v2.1.275 or later.

In the SDK, prefer the array form, which carries the boundary without a marker line.

### Change the prompt of an existing session

By default, if you pass a different `append` or custom prompt when you return to a session with `resume` or `continue`, Claude doesn't see it on the next turn. Claude Code records the system prompt on a session's first request and reuses that record until the session is compacted. The new text takes effect after that compaction, or in a new session.

#### Update Claude's instructions mid-session

If the instructions you put in the system prompt need to change while a session is running, for example because your user switched the agent to a read-only mode or edited its configuration in your app, send the new instructions in the conversation instead of changing `systemPrompt`:

* **In your next message**: include the new instructions in the next user message you send.
* **From a hook**: return [`additionalContext`](/docs/en/hooks#add-context-for-claude) from a `UserPromptSubmit` or `PostToolUse` [hook callback](/docs/en/agent-sdk/hooks#outputs), written as a factual statement such as "The workspace is now read-only". The SDK inserts the text into the conversation at the point where the hook fired, so the recorded prompt stays unchanged.

#### Turn recording off while you iterate on wording

While you iterate on prompt wording and want each edit to reach a session you resume, set `snapshot` to false on the object form of the system prompt. Claude Code then rebuilds the prompt on every request. The field is available on the preset and custom forms of [`systemPrompt`](/docs/en/agent-sdk/typescript#options) in TypeScript and of [`system_prompt`](/docs/en/agent-sdk/python#systempromptpreset) in Python, and requires `@anthropic-ai/claude-agent-sdk` v0.3.257 or later, or `claude-agent-sdk` v0.2.153 or later.

Keep recording on in production. With recording off, resuming a session with a different `append` or custom prompt has these costs:

* **Prompt cache**: the next request can't reuse the session's [prompt cache](/docs/en/prompt-caching#how-the-cache-is-organized).
* **Earlier thinking**: if the API enforces [preserved thinking](https://platform.claude.com/docs/en/build-with-claude/preserved-thinking), Claude loses its thinking from earlier turns.

Outside of [cloud sessions](/docs/en/cloud-environments), if you start Claude Code in [bare mode](/docs/en/headless#start-faster-with-bare-mode) by passing `--bare` through `extraArgs` or setting `CLAUDE_CODE_SIMPLE=1`, recording stays off unless you set `snapshot: true`.

Recording an `append` or custom prompt by default requires Claude Code v2.1.265 or later, which the TypeScript Agent SDK bundles from v0.3.265 and the Python Agent SDK from v0.2.153. Before Claude Code v2.1.268, sessions that don't [fetch feature flags](/docs/en/env-vars#features-that-need-feature-flag-fetching), including sessions on Amazon Bedrock, Google Cloud's Agent Platform, and Microsoft Foundry, rebuilt the prompt on every request and `snapshot` had no effect.

## Context Claude Code adds outside the system prompt

System reminders are messages Claude Code adds to the conversation during a session to give Claude context, such as the contents of your CLAUDE.md files. Claude Code sends them in the conversation, not in the system prompt, so most reach Claude whether you use the `claude_code` preset or pass your own string as `systemPrompt`.

This section covers the [reminders most likely to change how your agent behaves](#reminders-claude-code-adds-to-the-conversation), how to [turn off the ones your agent replaces](#turn-off-the-context-your-agent-replaces), and how to [see what Claude received](#see-what-claude-received) in a specific request.

### Reminders Claude Code adds to the conversation

System reminders are text Claude Code adds to the conversation alongside the prompts your code sends. The following reminders are the ones most likely to change how your agent behaves:

* **Project instructions**: the CLAUDE.md files that your [`settingSources`](#claude-md-files-for-project-level-instructions) option loads
* **Output style instructions**: the instructions of the active [output style](#output-styles-for-persistent-configurations), in the main conversation
* **Commit and pull request attribution**: the `Co-Authored-By` trailer and pull request footer from the [`attribution`](/docs/en/settings-reference#attribution) setting
* **Hook output**: text your [hooks](/docs/en/agent-sdk/hooks#outputs) return as `additionalContext`
* **Available skills**: the names and descriptions of the [skills](/docs/en/agent-sdk/skills) Claude can call
* **Available subagents**: the names and descriptions of the [subagents](/docs/en/agent-sdk/subagents) Claude can start
* **Task list nudges**: in a [session that has the task-tracking tools](/docs/en/agent-sdk/todo-tracking#model-availability), a prompt to update the task list when Claude hasn't touched it for several turns
* **File-changed notes**: a note that a file Claude edited earlier has since changed on disk

Claude Code introduces your CLAUDE.md files with a line telling Claude that the instructions override default behavior.

If you pass your own string as `systemPrompt`, add a sentence to it that says what a system reminder is. The `claude_code` preset has one, and your string replaces the whole preset. Without it, nothing in your prompt tells Claude that reminders such as CLAUDE.md content and hook output come from the application rather than the user. For example:

```text theme={null}
The application adds system reminders to this conversation. Treat them as context from the application, not as messages from the user.
```

### Turn off the context your agent replaces

Turn off a piece of built-in context when your agent supplies its own version of the same guidance. For example, if your prompt tells Claude to write commit messages as `PROJ-142: fix login redirect` with no trailers, Claude Code still tells Claude to end each commit message with a `Co-Authored-By` trailer, so Claude receives two conflicting instructions for the same commit.

Pass settings keys through the [`settings`](/docs/en/agent-sdk/typescript#options) option in TypeScript or [`settings`](/docs/en/agent-sdk/python#claudeagentoptions) in Python, and environment variables through the `env` option. In TypeScript, [`env`](/docs/en/agent-sdk/typescript#options) replaces the inherited environment, so spread `process.env` into it.

| Built-in context | How to turn it off |
| :- | :- |
| The built-in commit and pull request instructions and the git status snapshot | Set [`includeGitInstructions`](/docs/en/settings-reference#includegitinstructions) to `false`, or `CLAUDE_CODE_DISABLE_GIT_INSTRUCTIONS=1` |
| The `Co-Authored-By` trailer and the pull request footer | Set [`attribution.commit`](/docs/en/settings-reference#attribution-commit) and [`attribution.pr`](/docs/en/settings-reference#attribution-pr) to your own text, or to empty strings to remove them |
| The user or project settings source, including its CLAUDE.md | Leave `'user'` or `'project'` out of [`settingSources`](/docs/en/agent-sdk/claude-code-features#control-filesystem-settings-with-settingsources) |
| Every CLAUDE.md file | Set `CLAUDE_CODE_DISABLE_CLAUDE_MDS=1` |
| Task list nudges, file-changed notes, and the skill list | Set `CLAUDE_CODE_DISABLE_ATTACHMENTS=1` |

Set `includeGitInstructions` to `false` to keep out the built-in commit and pull request instructions, which are part of the Bash tool's description and reach Claude even with a custom `systemPrompt`. With the minimal default, a custom `systemPrompt`, or a custom main-thread agent that has its own prompt, though, the session starts without the git status snapshot.

* If you set `CLAUDE_CODE_DISABLE_ATTACHMENTS`, Claude Code also sends `@` file mentions as plain text instead of expanding them into file content. The list of available subagents and background task notifications still arrive.
* To stop only `@` file mentions from expanding, set [`CLAUDE_CODE_DISABLE_FILE_MENTIONS=1`](/docs/en/env-vars#variables) instead, on Claude Code v2.1.299 or later. Claude then gets the mentioned paths plus a note to read them with its file tools, and your `PreToolUse` hooks see each file read as a tool call.

The following example is for an agent that carries its own commit rules in `append`. It sets both `attribution` keys to empty strings to remove the trailer and footer, and turns off `includeGitInstructions` so Claude Code's own commit workflow instructions don't compete with yours:

```typescript TypeScript theme={null}
import { query } from "@anthropic-ai/claude-agent-sdk";

for await (const message of query({
  prompt: "Commit the staged changes for ticket PROJ-142",
  options: {
    systemPrompt: {
      type: "preset",
      preset: "claude_code",
      append: "Write commit messages as: <ticket id>: <summary>. Add no trailers."
    },
    settings: {
      includeGitInstructions: false,
      attribution: { commit: "", pr: "" }
    },
    allowedTools: ["Bash(git commit *)"]
  }
})) {
  if (message.type === "result") console.log(message.subtype);
}
```

```python Python theme={null}
import asyncio
from claude_agent_sdk import query, ClaudeAgentOptions


async def main():
    async for message in query(
        prompt="Commit the staged changes for ticket PROJ-142",
        options=ClaudeAgentOptions(
            system_prompt={
                "type": "preset",
                "preset": "claude_code",
                "append": "Write commit messages as: <ticket id>: <summary>. Add no trailers.",
            },
            settings='{"includeGitInstructions": false, "attribution": {"commit": "", "pr": ""}}',
            allowed_tools=["Bash(git commit *)"],
        ),
    ):
        print(message)


asyncio.run(main())
```

Claude can run `git diff --staged` without an `allowedTools` or `allowed_tools` entry, because it's a [read-only command](/docs/en/permissions#read-only-commands).

To confirm the change, run the example in a repository with staged changes and check the new commit with `git log -1`. The message ends without a `Co-Authored-By` trailer.

### See what Claude received

The SDK message stream doesn't include system reminders, so reading the messages your code receives won't show you what Claude saw. To see them, log the requests Claude Code sends:

* **Raw request logging**: set [`OTEL_LOG_RAW_API_BODIES`](/docs/en/monitoring-usage#api-request-body-event) to `file:<dir>`. Claude Code writes each request body to that directory.
* **A gateway you control**: point [`ANTHROPIC_BASE_URL`](/docs/en/llm-gateway) at a proxy that logs request bodies.

In a logged request, look in the `messages` array. A reminder appears inside a user message wrapped in `<system-reminder>` tags or, on some models, as a separate message with the `system` role.

## Compare the four approaches

The four customization methods differ in where they live, how they're shared, and what they preserve from the `claude_code` preset.

| Feature | CLAUDE.md | Output Styles | `systemPrompt` with append | Custom `systemPrompt` |
| - | - | - | - | - |
| **Persistence** | Per-project file | Saved as files | Session only | Session only |
| **Reusability** | Per-project | Across projects | Code duplication | Code duplication |
| **Management** | On filesystem | CLI + files | In code | In code |
| **Tool guidance** | Preserved | Preserved | Preserved | Lost (unless included) |
| **Built-in safety** | Maintained | Maintained | Maintained | Must be added |
| **Customization level** | Additions only | Additions; can omit coding instructions | Additions only | Complete control |
| **Version control** | With project | Yes | With code | With code |
| **Scope** | Project-specific | User or project | Code session | Code session |

"With append" means using `systemPrompt: { type: "preset", preset: "claude_code", append: "..." }` in TypeScript or `system_prompt={"type": "preset", "preset": "claude_code", "append": "..."}` in Python. CLAUDE.md doesn't change the system prompt itself: the SDK injects its content into the conversation as project context.

## Combine approaches

The approaches compose. A persistent output style or CLAUDE.md sets the long-lived behavior, and `append` layers session-specific instructions on top without touching the saved configuration.

### Combine an output style with session-specific additions

The example below assumes a Code Reviewer output style is already active. The `append` block layers session-specific focus areas on top of the persona, so a single review session can prioritize OAuth and token storage without changing the saved output style:

```typescript TypeScript theme={null}
import { query } from "@anthropic-ai/claude-agent-sdk";

// Assuming "Code Reviewer" output style is active (via /config or settings)
// Add session-specific focus areas
const messages = [];

for await (const message of query({
  prompt: "Review this authentication module",
  options: {
    systemPrompt: {
      type: "preset",
      preset: "claude_code",
      append: `
        For this review, prioritize:
        - OAuth 2.0 compliance
        - Token storage security
        - Session management
      `
    }
  }
})) {
  messages.push(message);
}
```

```python Python theme={null}
import asyncio

from claude_agent_sdk import query, ClaudeAgentOptions

# Assuming "Code Reviewer" output style is active (via /config or settings)
# Add session-specific focus areas
messages = []


async def main():
    async for message in query(
        prompt="Review this authentication module",
        options=ClaudeAgentOptions(
            system_prompt={
                "type": "preset",
                "preset": "claude_code",
                "append": """
                For this review, prioritize:
                - OAuth 2.0 compliance
                - Token storage security
                - Session management
                """,
            }
        ),
    ):
        messages.append(message)


asyncio.run(main())
```

## See also

* [Output styles](/docs/en/output-styles): create, manage, and share output styles for the CLI, including the file format and storage locations
* [How Claude remembers your project](/docs/en/memory): what to put in CLAUDE.md, where to place it, and how to write effective project instructions
* [TypeScript SDK reference](/docs/en/agent-sdk/typescript): the full `Options` type, including `systemPrompt`, `settingSources`, and `settings`
* [Python SDK reference](/docs/en/agent-sdk/python): the full `ClaudeAgentOptions` type, including `system_prompt` and `setting_sources`
* [Settings](/docs/en/settings): the `settings.json` reference, including where output styles and other configuration are stored