# Observability with OpenTelemetry
Source: https://code.claude.com/docs/en/agent-sdk/observability

Export traces, metrics, and events from the Agent SDK to your observability backend using OpenTelemetry.

When you run agents in production, you need visibility into what they did:

* which tools they called
* how long each model request took
* how many tokens were spent
* where failures occurred

The Agent SDK can export this data as OpenTelemetry traces, metrics, and log events to any backend that accepts the OpenTelemetry Protocol (OTLP), whether a hosted observability platform or a self-hosted collector.

To read token usage and cost directly from the SDK response stream instead of exporting to a backend, see [Track cost and usage](/docs/en/agent-sdk/cost-tracking).

> [!NOTE]
>
> For the Claude API or Managed Agents, see [OpenTelemetry for the Claude API](https://platform.claude.com/docs/en/manage-claude/opentelemetry).

## How telemetry flows from the SDK

The Agent SDK runs the Claude Code CLI as a child process and communicates with it over a local pipe. The CLI has OpenTelemetry instrumentation built in: it records spans around each model request and tool execution, emits metrics for token and cost counters, and emits structured log events for prompts and tool results. The SDK does not produce telemetry of its own. Instead, it passes configuration through to the CLI process, and the CLI exports directly to your collector.

Configuration is passed as environment variables. By default, the child process inherits your application's environment, so you can configure telemetry in either of two places:

* **Process environment:** set the variables in your shell, container, or orchestrator before your application starts. Every `query()` call picks them up automatically with no code change. This is the recommended approach for production deployments.
* **Per-call options:** set the variables in `ClaudeAgentOptions.env` (Python) or `options.env` (TypeScript). Use this when different agents in the same process need different telemetry settings. In Python, `env` is merged on top of the inherited environment. In TypeScript, `env` replaces the inherited environment entirely, so include `...process.env` in the object you pass.

The CLI exports three independent OpenTelemetry signals. Each has its own enable switch and its own exporter, so you can turn on only the ones you need.

| Signal | What it contains | Enable with |
| - | - | - |
| Metrics | Counters for tokens, cost, sessions, lines of code, and tool decisions | `OTEL_METRICS_EXPORTER` |
| Log events | Structured records for each prompt, API request, API error, and tool result | `OTEL_LOGS_EXPORTER` |
| Traces | Spans for each interaction, model request, tool call, and hook (beta) | `OTEL_TRACES_EXPORTER` plus `CLAUDE_CODE_ENHANCED_TELEMETRY_BETA=1` |

For metric names, event names, and attributes, see the Claude Code [Monitoring](/docs/en/monitoring-usage) reference. The Agent SDK emits the same data because it runs the same CLI. Span names are listed in [Read agent traces](#read-agent-traces) below.

## Enable telemetry export

To export telemetry to your collector, set `CLAUDE_CODE_ENABLE_TELEMETRY=1` and choose at least one exporter.

The following example sets the variables in a dictionary and passes them through `options.env`. The agent runs a single task, and the CLI exports spans, metrics, and events to the collector at `collector.example.com` while the loop consumes the response stream:

```python Python theme={null}
import asyncio
from claude_agent_sdk import query, ClaudeAgentOptions

OTEL_ENV = {
    "CLAUDE_CODE_ENABLE_TELEMETRY": "1",
    # Required for traces, which are in beta. Metrics and log events do not need this.
    "CLAUDE_CODE_ENHANCED_TELEMETRY_BETA": "1",
    # Choose an exporter per signal. Use otlp for the SDK; see the Note below.
    "OTEL_TRACES_EXPORTER": "otlp",
    "OTEL_METRICS_EXPORTER": "otlp",
    "OTEL_LOGS_EXPORTER": "otlp",
    # Standard OTLP transport configuration.
    "OTEL_EXPORTER_OTLP_PROTOCOL": "http/protobuf",
    "OTEL_EXPORTER_OTLP_ENDPOINT": "https://collector.example.com:4318",
    "OTEL_EXPORTER_OTLP_HEADERS": "Authorization=Bearer your-token",
}


async def main():
    options = ClaudeAgentOptions(env=OTEL_ENV)
    async for message in query(
        prompt="List the files in this directory", options=options
    ):
        print(message)


asyncio.run(main())
```

```typescript TypeScript theme={null}
import { query } from "@anthropic-ai/claude-agent-sdk";

const otelEnv = {
  CLAUDE_CODE_ENABLE_TELEMETRY: "1",
  // Required for traces, which are in beta. Metrics and log events do not need this.
  CLAUDE_CODE_ENHANCED_TELEMETRY_BETA: "1",
  // Choose an exporter per signal. Use otlp for the SDK; see the Note below.
  OTEL_TRACES_EXPORTER: "otlp",
  OTEL_METRICS_EXPORTER: "otlp",
  OTEL_LOGS_EXPORTER: "otlp",
  // Standard OTLP transport configuration.
  OTEL_EXPORTER_OTLP_PROTOCOL: "http/protobuf",
  OTEL_EXPORTER_OTLP_ENDPOINT: "https://collector.example.com:4318",
  OTEL_EXPORTER_OTLP_HEADERS: "Authorization=Bearer your-token",
};

for await (const message of query({
  prompt: "List the files in this directory",
  // env replaces the inherited environment in TypeScript, so spread
  // process.env first to keep PATH, ANTHROPIC_API_KEY, and other variables.
  options: { env: { ...process.env, ...otelEnv } },
})) {
  console.log(message);
}
```

Because the child process inherits your application's environment by default, you can achieve the same result by exporting these variables in a Dockerfile, Kubernetes manifest, or shell profile and omitting `options.env` entirely.

To confirm that export is working, check your collector's logs for incoming spans, metrics, and log events after the task completes. By default, your application sees no error when the endpoint is unreachable or rejects the data: the agent still runs, and the CLI discards the telemetry. To see exporter errors, set [`CLAUDE_CODE_OTEL_DIAG_STDERR=1`](/docs/en/env-vars) alongside the exporter variables. Read the errors through the SDK's `stderr` callback (Python) or `stderr` option (TypeScript).

> [!NOTE]
>
> The `console` exporter writes telemetry to standard output, which the SDK uses
> as its message channel. Do not set `console` as an exporter value when running
> through the SDK. To inspect telemetry locally, point
> `OTEL_EXPORTER_OTLP_ENDPOINT` at a local OpenTelemetry Collector instead.

### Flush telemetry from short-lived calls

The CLI batches telemetry and exports on an interval. On a clean process exit it attempts to flush pending data, but the flush is bounded by a short timeout, so spans can still be dropped if the collector is slow to respond. If your process is killed before the CLI shuts down, anything still in the batch buffer is lost. Lowering the export intervals reduces both windows.

By default, metrics export every 60 seconds and traces and logs export every 5 seconds. The following example shortens all three intervals so that data reaches the collector while a short task is still running:

```python Python theme={null}
OTEL_ENV = {
    # ... exporter configuration from the previous example ...
    "OTEL_METRIC_EXPORT_INTERVAL": "1000",
    "OTEL_LOGS_EXPORT_INTERVAL": "1000",
    "OTEL_TRACES_EXPORT_INTERVAL": "1000",
}
```

```typescript TypeScript theme={null}
const otelEnv = {
  // ... exporter configuration from the previous example ...
  OTEL_METRIC_EXPORT_INTERVAL: "1000",
  OTEL_LOGS_EXPORT_INTERVAL: "1000",
  OTEL_TRACES_EXPORT_INTERVAL: "1000",
};
```

## Read agent traces

With `CLAUDE_CODE_ENHANCED_TELEMETRY_BETA=1` set, each step of the agent loop becomes a span you can inspect in your tracing backend:

* **`claude_code.interaction`:** wraps a single turn of the agent loop, from receiving a prompt to producing a response.
* **`claude_code.llm_request`:** wraps each call to the Claude API, with model name, latency, and token counts as attributes.
* **`claude_code.tool`:** wraps each tool invocation, with child spans for the permission wait (`claude_code.tool.blocked_on_user`) and the execution itself (`claude_code.tool.execution`).
* **`claude_code.hook`:** wraps the [hooks](/docs/en/agent-sdk/hooks) that run for one of the [logged hook events](/docs/en/monitoring-usage#hook-execution-start-event), such as `PreToolUse`. Requires detailed beta tracing (`ENABLE_BETA_TRACING_DETAILED=1` and `BETA_TRACING_ENDPOINT`), a pair that also [changes where your logs and traces go](/docs/en/env-vars#variables).

The `llm_request`, `tool`, and `hook` spans are children of the enclosing `claude_code.interaction` span. When the agent spawns a subagent through the Agent tool, the subagent's `llm_request` and `tool` spans nest under that tool call's `claude_code.tool.execution` span, so the full delegation chain appears as one trace.

Spans carry a `session.id` attribute by default. To see several `query()` calls against the same [session](/docs/en/agent-sdk/sessions) as one timeline, filter on that attribute in your backend. Claude Code omits the attribute if you set `OTEL_METRICS_INCLUDE_SESSION_ID` to a falsy value. On Claude Code v2.1.300 or later, the main session's spans include the session ID in [`gen_ai.conversation.id`](/docs/en/monitoring-usage#span-attributes) even with that variable off.

> [!NOTE]
>
> Tracing is in beta. Span names and attributes may change between releases. See
> [Traces (beta)](/docs/en/monitoring-usage#traces-beta) in the Monitoring reference
> for the trace exporter configuration variables.

## Link traces to your application

The SDK automatically propagates W3C trace context into the CLI subprocess. When you call `query()` while an OpenTelemetry span is active in your application, the SDK injects `TRACEPARENT` and `TRACESTATE` into the child process environment, and the CLI reads them so its `claude_code.interaction` span becomes a child of your span. The agent run then appears inside your application's trace instead of as a disconnected root.

OTLP event log records emitted during the run carry the same trace context: with `TRACEPARENT` set, each record's `trace_id` and `span_id` match your application's trace, so you can join [events](/docs/en/monitoring-usage#events) to spans in your backend. Before v2.1.212, event records emitted outside an active span didn't carry `trace_id` or `span_id`.

When trace-context propagation is enabled, the CLI also forwards `TRACEPARENT` to every Bash and PowerShell command it runs. If a command launched through the Bash tool emits its own OpenTelemetry spans, those spans nest under the `claude_code.tool.execution` span that wraps the command.

Auto-injection is skipped when you set `TRACEPARENT` explicitly in `options.env`, so you can pin a specific parent context if needed. Interactive CLI sessions ignore inbound `TRACEPARENT` entirely; only Agent SDK and `claude -p` runs honor it. See [Traces (beta)](/docs/en/monitoring-usage#traces-beta) in the Monitoring reference for the full span and attribute reference.

## Tag telemetry from your agent

By default, the CLI reports `service.name` as `claude-code`. If you run several agents, or run the SDK alongside other services that export to the same collector, override the service name and add resource attributes so you can filter by agent in your backend.

The following example renames the service and attaches deployment metadata. These values are applied as OpenTelemetry resource attributes on every span, metric, and event the agent emits:

```python Python theme={null}
options = ClaudeAgentOptions(
    env={
        # ... exporter configuration from the Enable telemetry export example ...
        "OTEL_SERVICE_NAME": "support-triage-agent",
        "OTEL_RESOURCE_ATTRIBUTES": "service.version=1.4.0,deployment.environment=production",
    },
)
```

```typescript TypeScript theme={null}
const options = {
  env: {
    ...process.env,
    // ... exporter configuration from the Enable telemetry export example ...
    OTEL_SERVICE_NAME: "support-triage-agent",
    OTEL_RESOURCE_ATTRIBUTES:
      "service.version=1.4.0,deployment.environment=production",
  },
};
```

## Attribute actions to your end users

The CLI attaches [identity attributes](/docs/en/monitoring-usage#standard-attributes) to every event based on the credential it uses to call Anthropic. When you build an application that serves many end users from one deployment, these attributes identify your service's credential, not the end user on whose behalf the agent acted.

To make tool calls and MCP activity attributable to your application's end users, inject end-user identity as resource attributes on each `query()` call. Percent-encode values before interpolating them, since `OTEL_RESOURCE_ATTRIBUTES` [reserves commas, spaces, and equals signs](/docs/en/monitoring-usage#multi-team-organization-support). The following example attaches the requesting user and tenant to every span and event from one request. It assumes a `request` object from your web framework carrying the user and tenant IDs:

```python Python theme={null}
from urllib.parse import quote

options = ClaudeAgentOptions(
    env={
        # ... exporter configuration from the Enable telemetry export example ...
        # request is the incoming request object from your web framework.
        "OTEL_RESOURCE_ATTRIBUTES": f"enduser.id={quote(request.user_id)},tenant.id={quote(request.tenant_id)}",
    },
)
```

```typescript TypeScript theme={null}
const options = {
  env: {
    ...process.env,
    // ... exporter configuration from the Enable telemetry export example ...
    // request is the incoming request object from your web framework.
    OTEL_RESOURCE_ATTRIBUTES: `enduser.id=${encodeURIComponent(request.userId)},tenant.id=${encodeURIComponent(request.tenantId)}`,
  },
};
```

After you attach end-user identity, these events become a per-user audit trail you can forward to a Security Information and Event Management (SIEM) platform:

* `tool_decision` and `tool_result`: allowed and denied tool calls and their results, apart from [some refused calls](/docs/en/monitoring-usage#tool-decision-event)
* `mcp_server_connection`: MCP server connections and connection failures
* `permission_mode_changed`: permission mode changes from `setPermissionMode()` or `set_permission_mode()`

These events export as log records named with a `claude_code.` prefix, such as `claude_code.tool_decision`. See [Audit security events](/docs/en/monitoring-usage#audit-security-events) in the Monitoring reference for security-relevant events and the attributes each one carries.

## Control sensitive data in exports

Telemetry is structural by default. Durations, model names, and tool names are recorded on every span; token counts are recorded when the underlying API request returns usage data, so spans for failed or aborted requests may omit them. The content your agent reads and writes is not recorded by default. These opt-in variables add content to the exported data:

| Variable | Adds |
| - | - |
| `OTEL_LOG_USER_PROMPTS=1` | Prompt text on `claude_code.user_prompt` events and on the `claude_code.interaction` span |
| `OTEL_LOG_TOOL_DETAILS=1` | Tool input arguments such as file paths, shell commands, and search patterns on `claude_code.tool_result` events, and real agent, skill, plugin, and MCP server names on the [cost and token metrics](/docs/en/monitoring-usage#cost-counter). The policy or built-in rule the auto mode classifier named when it blocked a call, as [`classifier_category`](/docs/en/monitoring-usage#tool-decision-event) on `claude_code.tool_decision` events |
| `OTEL_LOG_TOOL_CONTENT=1` | A [`tool.output` span event](/docs/en/monitoring-usage#tool-output-span-event) on `claude_code.tool`, which can contain file contents, Bash output, and results from MCP tools, WebFetch, and WebSearch. Each attribute is truncated at 60 KB by default, configurable via `CLAUDE_CODE_OTEL_CONTENT_MAX_LENGTH`. Requires [tracing](#read-agent-traces) to be enabled. Span attributes carry tool content under [their own gates](/docs/en/monitoring-usage#new-context-gates) |
| `OTEL_LOG_RAW_API_BODIES` | Full Anthropic Messages API request and response JSON as `claude_code.api_request_body` and `claude_code.api_response_body` log events. Set to `1` for inline bodies truncated at [60 KB by default](/docs/en/monitoring-usage#common-configuration-variables), or `file:<dir>` for untruncated bodies on disk with a `body_ref` path in the event. Bodies can include the entire conversation history, with extended-thinking content redacted. Enabling this implies consent to everything the three variables above would reveal |

Leave these unset unless your observability pipeline is approved to store the data your agent handles. To also hide third-party plugin and skill names in [`plugin.name` and `skill.name`](/docs/en/monitoring-usage#cost-counter), set `OTEL_LOG_TOOL_DETAILS=0`. See [Security and privacy](/docs/en/monitoring-usage#security-and-privacy) in the Monitoring reference for attributes and redaction behavior.

## Related documentation

These guides cover adjacent topics for monitoring and deploying agents:

* [Track cost and usage](/docs/en/agent-sdk/cost-tracking): read token and cost data from the message stream without an external backend.
* [Hosting the Agent SDK](/docs/en/agent-sdk/hosting): deploy agents in containers where you can set OpenTelemetry variables at the environment level.
* [Monitoring](/docs/en/monitoring-usage): the reference for the environment variables, metrics, and events of the CLI.