# Agent SDK overview
Source: https://code.claude.com/docs/en/agent-sdk/overview

Build production AI agents with Claude Code as a library

An agent is an application that completes a task by planning its own steps and calling tools that read files, run commands, or edit code. The Agent SDK gives you the same tools, [agent loop](/docs/en/agent-sdk/agent-loop), and context management that power Claude Code, programmable in Python and TypeScript.

## Compare the Agent SDK to other Claude tools

The Agent SDK, the CLI, the Client SDK, and Managed Agents differ in who runs the agent, what comes built in, and how you reach it.

| You want to | Use | What you get |
| - | - | - |
| Embed Claude Code's agent in your own Python or TypeScript application, in a process you operate | **Agent SDK** | A library that runs the Claude Code binary, with Claude Code's [capabilities](#capabilities), such as built-in tools, permissions, sessions, and hooks. |
| Do interactive development or run one-off tasks from a terminal | [**Claude Code CLI**](/docs/en/overview) | The terminal interface, built for daily interactive use. |
| Call the Claude API directly from your own code | [**Client SDK**](https://platform.claude.com/docs/en/cli-sdks-libraries/overview) | Direct access to the Claude API from any of the client SDK languages. You write the tool loop yourself, or let the client SDK's beta [tool runner](https://platform.claude.com/docs/en/agents-and-tools/tool-use/tool-runner) drive it. |
| Have Anthropic host the agent, configured through the Claude API | [**Managed Agents**](https://platform.claude.com/docs/en/managed-agents/overview) | A hosted agent harness that runs the agent loop, with sessions in an Anthropic-managed cloud sandbox or a [self-hosted sandbox](https://platform.claude.com/docs/en/managed-agents/self-hosted-sandboxes) on your own infrastructure. Use it from the [SDK for your language](https://platform.claude.com/docs/en/managed-agents/quickstart#install-the-sdk), the `ant` CLI, or the REST API. |

To drive the same agent loop from a language other than Python or TypeScript, [run the CLI as a subprocess](/docs/en/headless) with the `-p` flag and `--output-format json`.

## Capabilities

These Claude Code capabilities are available in the SDK:

| Capability | What it does | Learn more |
| - | - | - |
| Built-in tools | Read, write, edit files, run commands, and search the web | [Tools reference](/docs/en/tools-reference) |
| Hooks | Run custom code at key points in the agent lifecycle | [Hooks](/docs/en/agent-sdk/hooks) |
| Subagents | Spawn specialized agents for focused subtasks | [Subagents](/docs/en/agent-sdk/subagents) |
| MCP | Connect external tools and data sources via the Model Context Protocol | [MCP](/docs/en/agent-sdk/mcp) |
| Permissions | Control which tools run automatically, which need approval | [Permissions](/docs/en/agent-sdk/permissions) |
| Sessions | Maintain context across exchanges, resume or fork later | [Sessions](/docs/en/agent-sdk/sessions) |
| Skills, commands, and memory | Load automatically from your project's `.claude/` and from `~/.claude/`, same as Claude Code | [Skills](/docs/en/agent-sdk/skills), [Commands](/docs/en/agent-sdk/skills#commands-in-agent-sdk-sessions), [Memory](/docs/en/agent-sdk/modifying-system-prompts#claude-md-files-for-project-level-instructions), [Configuration loading](/docs/en/agent-sdk/claude-code-features) |
| Plugins | Package skills, agents, hooks, and MCP servers, and load them by local path | [Plugins](/docs/en/agent-sdk/plugins) |

## Get started

Follow the [Quickstart](/docs/en/agent-sdk/quickstart) to install the SDK, set your API key, and build your first agent, one that finds and fixes bugs in existing code.

> [!NOTE]
>
> Unless previously approved, Anthropic does not allow third party developers to offer claude.ai login or rate limits for their products, including agents built on the Claude Agent SDK. Use the API key authentication methods described in the [Quickstart](/docs/en/agent-sdk/quickstart) instead.

## Changelog

View the full changelog for SDK updates, bug fixes, and new features:

* **TypeScript SDK**: [view CHANGELOG.md](https://github.com/anthropics/claude-agent-sdk-typescript/blob/main/CHANGELOG.md)
* **Python SDK**: [view CHANGELOG.md](https://github.com/anthropics/claude-agent-sdk-python/blob/main/CHANGELOG.md)

## Report bugs

If you encounter bugs or issues with the Agent SDK:

* **TypeScript SDK**: [report issues on GitHub](https://github.com/anthropics/claude-agent-sdk-typescript/issues)
* **Python SDK**: [report issues on GitHub](https://github.com/anthropics/claude-agent-sdk-python/issues)

## Branding guidelines

For partners integrating the Claude Agent SDK, use of Claude branding is optional. When referencing Claude in your product:

**Allowed:**

* "Claude Agent", preferred for dropdown menus
* "Claude", when within a menu already labeled "Agents"
* "\{YourAgentName} Powered by Claude", if you have an existing agent name

**Not permitted:**

* "Claude Code" or "Claude Code Agent"
* Claude Code-branded ASCII art or visual elements that mimic Claude Code

Your product should maintain its own branding and not appear to be Claude Code or any Anthropic product. For questions about branding compliance, contact the Anthropic [sales team](https://www.anthropic.com/contact-sales).

## License and terms

Use of the Claude Agent SDK is governed by [Anthropic's Commercial Terms of Service](https://www.anthropic.com/legal/commercial-terms), including when you use it to power products and services that you make available to your own customers and end users, except to the extent a specific component or dependency is covered by a different license as indicated in that component's LICENSE file.

## Next steps

These resources cover deeper technical detail and example projects for building with the Agent SDK.

* [Quickstart](/docs/en/agent-sdk/quickstart): build your first agent that finds and fixes bugs
* [Migration guide](/docs/en/agent-sdk/migration-guide): migrate from the Claude Code SDK packages to the Agent SDK
* [Agent loop](/docs/en/agent-sdk/agent-loop): how Claude plans, calls tools, and decides when a task is done
* [Example agents](https://github.com/anthropics/claude-agent-sdk-demos): demo apps for local development
* [TypeScript SDK](/docs/en/agent-sdk/typescript): full TypeScript API reference and examples
* [Python SDK](/docs/en/agent-sdk/python): full Python API reference and examples
* [Agent harness design](https://claude.com/blog/a-harness-for-every-task-dynamic-workflows-in-claude-code): how the Claude Code team uses dynamic workflows to orchestrate many subagents at once