# Configure permissions
Source: https://code.claude.com/docs/en/agent-sdk/permissions

Control how your agent uses tools with permission modes, hooks, and declarative allow/deny rules.

The Claude Agent SDK provides permission controls to manage how Claude uses tools. Use permission modes and rules to define what's allowed automatically, and the [`canUseTool` callback](/docs/en/agent-sdk/user-input) to handle calls that still need approval.

## How permissions are evaluated

When Claude requests a tool, Claude Code checks the call at these steps. Each step can decide the call, send it to your `canUseTool` callback, or pass it on:

**1. Hooks**

Run [hooks](/docs/en/agent-sdk/hooks). A hook can deny the call outright or pass it on. A hook that returns `allow` doesn't skip the deny-rule and ask-rule steps, which are evaluated regardless of the hook result.

A `PreToolUse` hook that returns `allow` also can't approve an `rm` or `rmdir` command whose target Claude Code recognizes as a [critical path](/docs/en/permission-modes#critical-paths), such as `rm -rf ~`. For what that `allow` does in plan mode, see [Hook approvals in plan mode](/docs/en/permissions#hook-approvals-in-plan-mode).

**2. Deny rules**

If a deny rule from `disallowed_tools` or from a [settings file the SDK loads](#rules-in-settings-files) matches, the call is denied and [`canUseTool`](/docs/en/agent-sdk/user-input) isn't called. The call is denied this way even in [`bypassPermissions`](#bypass-permissions-mode-bypasspermissions) mode and when a hook returned `allow`.

**3. Ask rules**

Check `ask` rules from [settings.json](/docs/en/settings-reference#permission-settings). With sandboxing on, see [when a bare `Bash` ask rule applies](/docs/en/permissions#how-permissions-interact-with-sandboxing). If an ask rule applies, the call falls through to your [`canUseTool` callback](/docs/en/agent-sdk/user-input) for confirmation, even in `bypassPermissions` mode.

Tools that require user interaction behave the same way. `AskUserQuestion` and MCP tools whose server sets [`_meta["anthropic/requiresUserInteraction"]`](/docs/en/mcp#require-approval-for-a-specific-tool) fall through to the callback, even when an allow rule matches. In `dontAsk` mode both cases are denied instead, because that mode turns each prompt into a denial. The MCP annotation requires Claude Code v2.1.199 or later.

[claude.ai connector](/docs/en/mcp#organization-controls-on-connector-tools) tools your organization has set to `ask` also leave the flow at this step. Every call falls through to the callback, even in `bypassPermissions` mode and even when an allow rule matches. The callback receives the reason `Your organization requires approval for this tool`. In `dontAsk` mode the call is denied instead, because that mode never prompts.

In the TypeScript SDK, if you set a custom tool's `permission_policy` to [`always_ask`](/docs/en/agent-sdk/custom-tools#require-approval-for-specific-tools), no allow rule approves its calls, not even an `allowedTools` entry. In `dontAsk` mode Claude Code denies those calls, and in `auto`, `plan`, or `bypassPermissions` mode it [can approve them](/docs/en/agent-sdk/typescript#permission-modes-that-can-approve-an-always_ask-call) before your callback runs.

**4. Permission mode**

Apply the active [permission mode](#permission-modes):

* In [`bypassPermissions` mode](#bypass-permissions-mode-bypasspermissions), Claude Code approves each call that reaches this step unless it's one of the [actions no mode auto-approves](/docs/en/permission-modes#actions-no-mode-auto-approves).
* In `acceptEdits` mode, Claude Code approves the file operations listed under [Accept edits mode](#accept-edits-mode-acceptedits).
* In `plan` mode, some calls reach your callback, and others can go to auto mode's classifier instead. For more information, see [Plan mode](#plan-mode-plan).
* In `default` and `dontAsk` mode, the call goes on to the allow rules.
* For `auto` mode, see [Auto mode](#auto-mode-auto).

**5. Allow rules**

Check `allow` rules (from `allowed_tools` and settings.json). Most calls that match a rule are approved. Exceptions include the calls under [Handle calls that an allow rule doesn't approve](#calls-an-allow-rule-never-approves). Calls that don't need a rule, such as a file read inside your working directories or a [read-only Bash command](/docs/en/permissions#read-only-commands), are approved at this step too.

**6. canUseTool callback**

If no earlier step resolves the request, call your [`canUseTool` callback](/docs/en/agent-sdk/user-input) for a decision. In `dontAsk` mode, this step is skipped and the tool is denied, though a [mod](/docs/en/plugins/mods/overview) you installed can still approve [some such calls](/docs/en/permissions#precedence-among-rules-hooks-and-mods).

In the TypeScript SDK, if you set [`permissionPrompts: 'none'`](/docs/en/agent-sdk/typescript#options), your callback isn't called at this step. A [`PermissionRequest` hook](/docs/en/hooks#permissionrequest) still gets a chance to decide, and if it doesn't, Claude Code denies the call. The option requires Claude Code v2.1.259 or later.

![Diagram of the six-step permission evaluation flow matching the steps above: a tool request passes through hooks, deny rules, ask rules, permission mode, allow rules, and canUseTool. Hooks, deny rules, and canUseTool can route down to Blocked; permission mode bypass, allow rules, and canUseTool can route up to Execute; ask rules route to canUseTool.](https://mintcdn.com/claude-code/gL7ZNMqlDOLl_1GR/images/agent-sdk/permissions-flow.svg?fit=max\&auto=format\&n=gL7ZNMqlDOLl_1GR\&q=85\&s=7e32b1985e8021ea3e20c937421ff212)

> [!NOTE]
>
> If you load a plugin that contains a [mod](/docs/en/plugins/mods/overview), see [where a mod's decisions fit among rules and hooks](/docs/en/permissions#precedence-among-rules-hooks-and-mods).

### `CLAUDE_SDK_CAN_USE_TOOL_SHADOWED` warning

If your TypeScript app prints a `CLAUDE_SDK_CAN_USE_TOOL_SHADOWED` warning, some tool calls can be approved without reaching your `canUseTool` callback. If your callback already receives every call you want to check, leave your configuration as it is.

To find which option approves those calls, read the warning's text:

* **`permissionMode: 'bypassPermissions'`**: the warning starts with `canUseTool will not be invoked: permissionMode 'bypassPermissions'`. To check the approved calls, put your callback's checks in a [`PreToolUse` hook](/docs/en/agent-sdk/hooks), which runs for those calls too.
* **An `allowedTools` entry that is only a tool name, such as `"Read"`**: the warning lists each such entry after `canUseTool will not be invoked for:`.

  To clear the warning, remove each listed entry from `allowedTools`. In [`default` mode](#permission-modes), calls that need approval then reach your callback, unless another [allow rule](#allow-and-deny-rules) matches them.

## Allow and deny rules

To approve some tool calls in advance and block others, add allow and deny rules with these options:

* **TypeScript**: `allowedTools` and `disallowedTools`
* **Python**: `allowed_tools` and `disallowed_tools`

Claude can still call any tool in the session that you omit from both options. If the call needs approval, it falls through to the [permission mode](#permission-modes).

The following table shows the effect of example entries:

| Option | Effect |
| :- | :- |
| `allowed_tools=["Read", "Grep"]` | `Read` and `Grep` are auto-approved, apart from [reads from network paths](/docs/en/permissions#network-paths). |
| `disallowed_tools=["Bash"]` | The `Bash` tool definition is removed from the request. |
| `disallowed_tools=["Bash(rm *)"]` | `Bash` stays available. Calls matching `rm *` [as written](/docs/en/permissions#bash-rule-limits) are denied in every permission mode, including `bypassPermissions`. Other `Bash` calls, including `/bin/rm`, fall through to the permission mode. |
| `disallowed_tools=["*"]` | Tool-name globs are supported in deny rules: `"*"` matches every tool and `"mcp__*"` matches every MCP tool across all servers. |

Allow rules accept tool-name globs only after a literal `mcp__<server>__` prefix that names one server you configured, as in these examples:

* `mcp__puppeteer__*` matches every tool from the `puppeteer` server
* `mcp__github__get_*` matches the `get_` tools from the `github` server

A glob that doesn't name a server, such as `allowed_tools=["*"]` or `allowed_tools=["mcp__*"]`, is ignored and doesn't auto-approve anything.

### Allow a whole tool or only matching calls

Which calls an allow rule approves depends on how you write it:

* **Bare name**: an entry like `Edit` auto-approves most calls to that tool. Exceptions include `Edit` and `Write` calls on [protected paths](/docs/en/permission-modes#protected-paths) in a local session, and the [actions no mode auto-approves](/docs/en/permission-modes#actions-no-mode-auto-approves).
* **Scoped rule**: an entry like `Bash(npm test *)` auto-approves calls that match it, and other `Bash` calls that need approval fall through to the permission mode.

> [!WARNING]
>
> Calls approved by an allow rule, `acceptEdits` mode, or `bypassPermissions` mode silently skip the permission checks in your [`canUseTool` callback](/docs/en/agent-sdk/user-input). To check those calls, use a [`PreToolUse` hook](/docs/en/agent-sdk/hooks), which runs for them too.

### Handle calls that an allow rule doesn't approve

If calls to a tool you allowed still reach your `canUseTool` callback, check whether they're in the following list or are a file-reading tool's [reads from a network path](/docs/en/permissions#network-paths). No [allow rule](#allow-and-deny-rules) approves these calls.

In [`dontAsk` mode](#permission-modes), Claude Code denies most of them without calling your callback. In other modes, handle the listed calls as follows:

* `AskUserQuestion`, MCP tools marked [`_meta["anthropic/requiresUserInteraction"]`](/docs/en/mcp#require-approval-for-a-specific-tool), and connector tools [your organization set to `ask`](/docs/en/mcp#organization-controls-on-connector-tools): answer them in the callback. [Handle clarifying questions](/docs/en/agent-sdk/user-input#handle-clarifying-questions) shows how to answer `AskUserQuestion`, and a connector call arrives with the reason `Your organization requires approval for this tool`
* Custom tools your application marks [`always_ask`](/docs/en/agent-sdk/custom-tools#require-approval-for-specific-tools): decide the call in the callback. To stop these calls arriving, [change the policy mid-session](/docs/en/agent-sdk/typescript#mcpsdkserverconfigwithinstance). In `auto`, `plan`, and `bypassPermissions` mode the call can instead be approved before the callback, in the cases listed under [Permission modes that can approve an `always_ask` call](/docs/en/agent-sdk/typescript#permission-modes-that-can-approve-an-always_ask-call)
* `RemoteTrigger` tool calls that create, change, or run a [cloud scheduled task](/docs/en/routines): allow or deny each call that reaches the callback. `bypassPermissions` mode approves these calls before the callback runs, and [auto mode's classifier](/docs/en/permission-modes#eliminate-prompts-with-auto-mode) can too
* Recognized `rm` and `rmdir` [critical-path removals](/docs/en/permission-modes#critical-paths): allow or deny each removal that reaches the callback. For which permission modes ask and which deny, see [Critical-path removals in each permission mode](/docs/en/permission-modes#critical-path-removals-in-each-permission-mode)

### Lock down an agent

For a locked-down agent, pair `allowedTools` with `permissionMode: "dontAsk"`:

```typescript theme={null}
const options = {
  allowedTools: ["Read", "Glob", "Grep"],
  permissionMode: "dontAsk" as const
};
```

The listed `Read`, `Glob`, and `Grep` calls are approved, apart from the [actions no mode auto-approves](/docs/en/permission-modes#actions-no-mode-auto-approves) and [reads from network paths](/docs/en/permissions#network-paths). Every other call that would prompt is denied instead, though a [mod](/docs/en/plugins/mods/overview) you installed can still approve [some of those calls](/docs/en/permissions#precedence-among-rules-hooks-and-mods).

Calls that need no approval in `default` mode run whether or not you list them. These include [read-only Bash commands](/docs/en/permissions#read-only-commands), tools like `Agent` that don't ask before running, and file reads inside your working directories. To hide a built-in tool from Claude entirely rather than deny its calls, add its bare name to `disallowedTools`.

> [!WARNING]
>
> In [`bypassPermissions` mode](#bypass-permissions-mode-bypasspermissions), Claude Code also approves most calls to tools you didn't list in `allowed_tools`, such as shell commands and file edits. To block specific tools, use the `disallowed_tools` option.

### Set rules in settings files

You can configure allow, deny, and ask rules in `.claude/settings.json`. Claude Code reads these rules by default. If you set the `setting_sources` option (TypeScript: `settingSources`), include `"project"` for them to apply. See [Permission settings](/docs/en/settings-reference#permission-settings) for the rule syntax.

For when allow rules in a project's `.claude/settings.json` apply, see [Project allow rules and workspace trust](/docs/en/permissions#project-allow-rules-and-workspace-trust).

### Path patterns in rules

Scoped rules for `Read` and `Edit` take a path pattern. `Edit(path)` rules govern all built-in tools that write files, including `Write` and `NotebookEdit`, so write a path rule for any of them as `Edit(path)`. If you write a path rule as `Write(path)` or `NotebookEdit(path)`, it [matches no call](/docs/en/permissions#path-rules-that-never-match) and has no effect.

In `allowed_tools` and `disallowed_tools`, start a path pattern with `//` for an absolute path, or with a single `/` for a path inside the session's working directory:

* **`//path`**: with a deny rule of `Edit(//secrets/**)`, Claude Code blocks Claude's file tools from writing under `/secrets` on disk. A script that Claude runs and that opens files itself can still write under `/secrets`. To keep sandboxed commands from writing there, turn on [Bash sandboxing](/docs/en/sandboxing) and add the path to the [`denyWrite` setting](/docs/en/settings-reference#sandbox-filesystem-denywrite).
* **`/path`**: `Edit(/secrets/**)` matches the `secrets` directory inside the working directory.

For other ways to start a path pattern, see [Read and Edit rules](/docs/en/permissions#read-and-edit).

## Permission modes

Permission modes provide global control over how Claude uses tools. You can set the permission mode when calling `query()` or change it dynamically during streaming sessions.

With Claude Code v2.1.302 or later, your app starts in `default` mode unless you set a permission mode or it gets one from [`permissions.defaultMode`](/docs/en/settings-reference#permissions-defaultmode) in its settings files. In `default` mode, Claude Code denies any tool call needing approval unless you approve it through an allow rule, hook, `canUseTool` callback, or permission prompt tool. If tool calls are denied, see [Tool calls denied in `claude -p` and Agent SDK runs](/docs/en/permission-modes#which-mode-a-non-interactive-run-starts-in).

### Available modes

The SDK supports these permission modes:

| Mode | Description | Tool behavior |
| :- | :- | :- |
| `default` | Standard permission behavior | No mode-based auto-approvals; calls that need approval and match no allow rule trigger your `canUseTool` callback |
| `dontAsk` | Deny calls that need approval | Calls that would show a permission prompt are denied without calling `canUseTool`, though a [mod](/docs/en/plugins/mods/overview) you installed can still approve [some of those calls](/docs/en/permissions#precedence-among-rules-hooks-and-mods). [Most calls that match an allow rule](#calls-an-allow-rule-never-approves) still run |
| `acceptEdits` | Auto-accept file edits | File edits and [filesystem operations](#accept-edits-mode-acceptedits) (`mkdir`, `rm`, `mv`, etc.) inside your [working directories](/docs/en/permissions#working-directories) are automatically approved |
| `bypassPermissions` | Bypass permission checks | Tools run without permission prompts, except for the [actions no mode auto-approves](/docs/en/permission-modes#actions-no-mode-auto-approves) and, outside a [cloud session](/docs/en/claude-code-on-the-web), custom tools your application [marks `always_ask`](/docs/en/agent-sdk/custom-tools#require-approval-for-specific-tools). Use with caution |
| `plan` | Planning mode | Claude explores and plans. For which calls reach your `canUseTool` callback, see [Plan mode](#plan-mode-plan) |
| `auto` | Model-classified approvals | A model classifier reviews actions such as shell commands and network requests, allowing or blocking each one it reviews. See [Auto mode](/docs/en/permission-modes#eliminate-prompts-with-auto-mode) for availability and the decision order |

> [!WARNING]
>
> **Subagent inheritance:** If your main session is in [plan mode](/docs/en/permission-modes#analyze-before-you-edit-with-plan-mode), a subagent whose [`AgentDefinition`](/docs/en/agent-sdk/typescript#agentdefinition) sets `permissionMode: "acceptEdits"` still runs in plan mode. Plan mode applies to the subagents you define too, so that handing work to one doesn't get around reviewing the plan first.
>
> The subagent inherits `plan`, `acceptEdits`, `auto`, or `bypassPermissions` from the main session, and under a `default`- or `dontAsk`-mode main session it runs in the mode you set. Even then, Claude Code never applies a `"bypassPermissions"` value, and applies an `"auto"` value only when [auto mode is available](/docs/en/permission-modes#eliminate-prompts-with-auto-mode) to that subagent. The `bypassPermissions` exception requires Claude Code v2.1.267 or later.
>
> Subagents may have different system prompts and less constrained behavior than your main agent, so inheriting `bypassPermissions` grants them full, autonomous system access. The [actions no mode auto-approves](/docs/en/permission-modes#actions-no-mode-auto-approves) still apply.

### Set permission mode

You can set the permission mode once when starting a query, or change it dynamically while the session is active.

> [tab] At query time
>
> Pass `permission_mode` (Python) or `permissionMode` (TypeScript) when creating a query.
>
> ```python Python theme={null}
> import asyncio
> from claude_agent_sdk import query, ClaudeAgentOptions
>
>
> async def main():
>     async for message in query(
>         prompt="Help me refactor this code",
>         options=ClaudeAgentOptions(
>             permission_mode="default",  # Set the mode here
>         ),
>     ):
>         if hasattr(message, "result"):
>             print(message.result)
>
>
> asyncio.run(main())
> ```
>
> ```typescript TypeScript theme={null}
> import { query } from "@anthropic-ai/claude-agent-sdk";
>
> async function main() {
>   for await (const message of query({
>     prompt: "Help me refactor this code",
>     options: {
>       permissionMode: "default" // Set the mode here
>     }
>   })) {
>     if ("result" in message) {
>       console.log(message.result);
>     }
>   }
> }
>
> main();
> ```

> [tab] During streaming
>
> Call `set_permission_mode()` (Python) or `setPermissionMode()` (TypeScript) to change the mode mid-session. For example, switch to `acceptEdits` after you review Claude's initial approach. The new mode takes effect immediately.
>
> ```python Python theme={null}
> import asyncio
> from claude_agent_sdk import ClaudeSDKClient, ClaudeAgentOptions
>
>
> async def main():
>     async with ClaudeSDKClient(
>         options=ClaudeAgentOptions(
>             permission_mode="default",  # Start in default mode
>         )
>     ) as client:
>         await client.query("Help me refactor this code")
>
>         # Change mode dynamically mid-session
>         await client.set_permission_mode("acceptEdits")
>
>         # Process messages with the new permission mode
>         async for message in client.receive_response():
>             if hasattr(message, "result"):
>                 print(message.result)
>
>
> asyncio.run(main())
> ```
>
> ```typescript TypeScript theme={null}
> import { query } from "@anthropic-ai/claude-agent-sdk";
>
> async function main() {
>   const q = query({
>     prompt: "Help me refactor this code",
>     options: {
>       permissionMode: "default" // Start in default mode
>     }
>   });
>
>   // Change mode dynamically mid-session
>   await q.setPermissionMode("acceptEdits");
>
>   // Process messages with the new permission mode
>   for await (const message of q) {
>     if ("result" in message) {
>       console.log(message.result);
>     }
>   }
> }
>
> main();
> ```

### Mode details

#### Accept edits mode (`acceptEdits`)

Auto-approves file operations so Claude can edit code without prompting. Other tools (like Bash commands that aren't filesystem operations) still require normal permissions.

**Auto-approved operations:**

* File edits with the Edit, Write, and NotebookEdit tools
* Filesystem commands: `mkdir`, `touch`, `rm`, `rmdir`, `mv`, `cp`, `sed`

Both apply to paths inside the working directory or a directory you add. In Python, add one with `add_dirs`, and in TypeScript with `additionalDirectories`. In `acceptEdits` mode, Claude Code doesn't auto-approve the request when Claude:

* Works on a path outside that scope
* Writes to a [protected path](/docs/en/permission-modes#protected-paths)
* Removes a path that Claude Code recognizes as a [critical path](/docs/en/permission-modes#critical-paths) with `rm` or `rmdir`
* Runs [`touch`](/docs/en/permission-modes#auto-approve-file-edits-with-acceptedits-mode) with, for example, an option, a glob, or a `timeout 5` or `LANG=C` prefix

**Use when:** you trust Claude's edits and want faster iteration, such as during prototyping or when working in an isolated directory.

#### Don't ask mode (`dontAsk`)

Claude Code denies calls that would show a permission prompt, without calling your [`canUseTool` callback](/docs/en/agent-sdk/user-input), though a [mod](/docs/en/plugins/mods/overview) you installed can still approve [some of those calls](/docs/en/permissions#precedence-among-rules-hooks-and-mods).

These calls still run:

* [Most calls that match an allow rule](#calls-an-allow-rule-never-approves), and most that a [`PreToolUse` hook](/docs/en/agent-sdk/hooks) approves
* Calls that don't need approval in `default` mode, such as file reads inside your working directories

A `PreToolUse` hook's `allow` doesn't approve a recognized [critical-path removal](/docs/en/permission-modes#critical-paths) such as `rm -rf ~`, a file-reading tool's read from a network path, or an [`always_ask`](/docs/en/agent-sdk/custom-tools#require-approval-for-specific-tools) tool call. The check that recognizes these removals [can miss some commands](/docs/en/permission-modes#critical-paths).

**Use when:** you run a headless agent and want a hard deny for each call that would otherwise prompt.

#### Bypass permissions mode (`bypassPermissions`)

Auto-approves tool uses without prompting, except the [actions no mode auto-approves](/docs/en/permission-modes#actions-no-mode-auto-approves). Hooks still execute and can block operations if needed. To avoid a startup failure on Linux and macOS, use this mode as a [non-root user](/docs/en/permission-modes#skip-all-checks-with-bypasspermissions-mode).

> [!WARNING]
>
> Claude has full system access in this mode. Only use in controlled environments where you trust all possible operations. Calls to tools you didn't list in `allowed_tools` are approved too.
>
> These controls still apply:
>
> * Deny rules, [`ask` rules that apply](#how-permissions-are-evaluated), and hooks are evaluated before the permission mode step and can still block a tool.
> * Connector tools [your organization set to `ask`](/docs/en/mcp#organization-controls-on-connector-tools), tools that require user interaction, recognized [critical-path removals](/docs/en/permission-modes#critical-paths), and Bash commands flagged [`Dangerous rm operation not ruled out`](/docs/en/permission-modes#dangerous-rm-operation-not-ruled-out) still fall through to your `canUseTool` callback. The check that recognizes critical-path removals [can miss some commands](/docs/en/permission-modes#critical-paths), and you can [turn off the critical-path removal prompt](/docs/en/permission-modes#turn-off-the-critical-path-removal-prompt-in-bypasspermissions-mode). Outside a [cloud session](/docs/en/claude-code-on-the-web), calls to custom tools your application [marks `always_ask`](/docs/en/agent-sdk/custom-tools#require-approval-for-specific-tools) fall through to the callback too.
>   * Under the sandbox's auto-allow mode, some critical-path removals in [inline scripts](/docs/en/permission-modes#removals-inside-nested-commands-and-inline-scripts) run without reaching the callback.
> * The [cross-session messaging safeguards](/docs/en/permission-modes#skip-all-checks-with-bypasspermissions-mode) still apply.

#### Plan mode (`plan`)

Claude explores the codebase and produces a plan. During planning, [`AskUserQuestion`](/docs/en/agent-sdk/user-input#handle-clarifying-questions) calls and most edits made with Claude's file tools outside [protected paths](/docs/en/permission-modes#protected-paths) reach your `canUseTool` callback, even when an allow rule matches. Those edits also reach your callback when a `PreToolUse` hook returns `allow`.

When [auto mode](/docs/en/permission-modes#eliminate-prompts-with-auto-mode) is available and no allow rule approves the call, Claude Code can send calls such as these to [auto mode's classifier](/docs/en/permission-modes#analyze-before-you-edit-with-plan-mode) instead of your callback:

* Shell commands
* Web fetches
* Web searches
* Calls to MCP tools that their server marks read-only

The classifier's review is on by default. To turn it off, set [`useAutoModeDuringPlan`](/docs/en/settings-reference#useautomodeduringplan) to `false` in either place:

* The `settings` option you pass to `query()`
* Your user settings

From February 16, 2027, on Claude Code v2.1.348 or later, this review can also be off in [sessions such as those on a cloud provider](/docs/en/permission-modes#permission-prompts-in-plan-mode). While the review is off, web searches and calls to MCP tools marked read-only reach your callback when no allow rule approves them.

For shell commands and web fetches, the table shows whether each call reaches your callback:

| Call during planning | Review on | Review off, or auto mode not available |
| :- | :- | :- |
| A [read-only](/docs/en/permissions#read-only-commands) shell command, such as `ls` | Runs without reaching your callback | Runs without reaching your callback |
| Any other shell command that no allow rule approves, except some [critical-path removals](/docs/en/permission-modes#critical-paths) | Goes to the classifier, which approves or refuses it without your callback | Reaches your callback |
| A `WebFetch` call to a [preapproved documentation domain](/docs/en/tools-reference#webfetch-tool-behavior) | Runs without reaching your callback | Runs without reaching your callback |
| Any other `WebFetch` call that no allow rule approves | Goes to the classifier, which approves or refuses it without your callback | Reaches your callback |

In [sessions that change on February 16, 2027](/docs/en/permission-modes#permission-prompts-in-plan-mode), if you enter plan mode from `dontAsk` mode, Claude Code can deny calls that would otherwise reach your callback.

For what happens after the classifier refuses several calls in a row, see [Repeated-block thresholds](/docs/en/permission-modes#repeated-block-thresholds).

> [!NOTE]
>
> To move a TypeScript session that starts in plan mode to `bypassPermissions` later, set `allowDangerouslySkipPermissions: true` from the start. Then call [`setPermissionMode()`](#set-permission-mode) when you want to switch. While the session is in plan mode, most edits made with Claude's file tools outside protected paths still reach your `canUseTool` callback.

**Use when:** you want Claude to produce a plan first, such as during code review or before a large change.

#### Auto mode (`auto`)

A classifier model reviews actions such as shell commands and network requests before they run, and allows or blocks each one it reviews. For the models and providers auto mode requires and the order it evaluates actions in, see [Eliminate permission prompts with auto mode](/docs/en/permission-modes#eliminate-prompts-with-auto-mode).

If you switch a session that's in auto mode to a model that auto mode doesn't support, using [`set_model()`](/docs/en/agent-sdk/python#claudesdkclient), [`setModel()`](/docs/en/agent-sdk/typescript#query-object), or [`applyFlagSettings()`](/docs/en/agent-sdk/typescript#applyflagsettings), the session changes to `default` mode:

* **What you see**: a `system` message with subtype `status` and `permissionMode` set to `"default"`, which the TypeScript SDK types as [`SDKStatusMessage`](/docs/en/agent-sdk/typescript#sdkstatusmessage). From then on, calls that need approval and match no allow rule reach your `canUseTool` callback.
* **To return to auto mode**: switch to a supported model, then call `set_permission_mode("auto")` or `setPermissionMode("auto")`. If you switch the model back without making that call, the session stays in `default` mode. While the unsupported model is active, the call fails with `Cannot set permission mode to auto: auto mode unavailable for this model`.

The change to `default` mode after a `set_model()`, `setModel()`, or `applyFlagSettings()` call requires Claude Code v2.1.299 or later.

## Related resources

For the other steps in the permission evaluation flow:

* [Handle approvals and user input](/docs/en/agent-sdk/user-input): interactive approval prompts and clarifying questions
* [Hooks guide](/docs/en/agent-sdk/hooks): run custom code at key points in the agent lifecycle
* [Permission rules](/docs/en/settings-reference#permission-settings): declarative allow/deny rules in `settings.json`