# Plugins in the SDK
Source: https://code.claude.com/docs/en/agent-sdk/plugins

Load custom plugins to extend Claude Code with skills, agents, hooks, and MCP servers through the Agent SDK

Plugins let you extend Claude Code with custom functionality that can be shared across projects. Through the Agent SDK, you can programmatically load plugins from local directories to add capabilities to your agent sessions. A plugin can include:

* **Skills**: capabilities Claude invokes autonomously when relevant. You can also invoke a plugin skill directly with `/plugin-name:skill-name`.
* **Agents**: specialized subagents for specific tasks
* **Hooks**: event handlers that respond to tool use and other events
* **MCP servers**: external tool integrations via Model Context Protocol

For complete information on plugin structure and how to create plugins, see [Plugins](/docs/en/plugins/overview).

## Loading plugins

Load plugins by providing their local file system paths in your options configuration. The `type` field must be `"local"`, the only value the SDK accepts. The SDK supports loading multiple plugins from different locations.

To use a plugin distributed through a [marketplace](/docs/en/plugins/overview) or remote repository, download it first and provide the local directory path. For the directory layout a plugin needs, see the [Plugin structure reference](#plugin-structure-reference) below.

```typescript TypeScript theme={null}
import { query } from "@anthropic-ai/claude-agent-sdk";

for await (const message of query({
  prompt: "Hello",
  options: {
    plugins: [
      { type: "local", path: "./my-plugin" },
      { type: "local", path: "/absolute/path/to/another-plugin" }
    ]
  }
})) {
  // Plugin commands, agents, and other features are now available
}
```

```python Python theme={null}
import asyncio
from claude_agent_sdk import query, ClaudeAgentOptions


async def main():
    async for message in query(
        prompt="Hello",
        options=ClaudeAgentOptions(
            plugins=[
                {"type": "local", "path": "./my-plugin"},
                {"type": "local", "path": "/absolute/path/to/another-plugin"},
            ]
        ),
    ):
        # Plugin commands, agents, and other features are now available
        pass


asyncio.run(main())
```

### Path specifications

Plugin paths can be:

* **Relative paths**: resolved relative to the `cwd` option (for example, `"./plugins/my-plugin"`)
* **Absolute paths**: full file system paths (for example, `"/home/user/plugins/my-plugin"`)

> [!NOTE]
>
> The path should point to the plugin's root directory: the parent of `skills/`, `agents/`, `hooks/`, `commands/`, or `.claude-plugin/`.

### Reload plugins in a running session

To apply a change to a plugin's skills, commands, agents, or hooks without starting a new session, call [`reloadPlugins()`](/docs/en/agent-sdk/typescript#query-object) on the TypeScript SDK's `Query` object. The Python SDK doesn't expose an equivalent method; send [`/reload-plugins`](/docs/en/plugins/cli-reference#reload-plugins) as a prompt in the session instead.

### Add plugins to a running session

In the TypeScript SDK, call [`reloadPlugins()`](/docs/en/agent-sdk/typescript#load-more-plugin-folders-with-addplugins) on the `Query` object that `query()` returned, and list the plugin directory in that call's `addPlugins` option. Each `addPlugins` entry is a `{ type: "local", path }` object with an absolute `path`. Requires TypeScript Agent SDK v0.3.301 or later.

In this example, `q` is the `Query` object that `query()` returned. The example adds one plugin directory to the running session and, after `reloadPlugins()` returns, prints the path of every plugin in the session:

```typescript theme={null}
const result = await q.reloadPlugins({
  addPlugins: [{ type: "local", path: "/home/user/plugins/another-plugin" }]
});

console.log(result.plugins.map((plugin) => plugin.path));
```

If the plugin loaded, the printed list includes `/home/user/plugins/another-plugin`. If that path is missing from the list, or `reloadPlugins()` rejects, see [When `reloadPlugins()` doesn't load the `addPlugins` folders](/docs/en/agent-sdk/typescript#when-reloadplugins-doesnt-load-the-addplugins-folders) for the causes.

## Verifying plugin installation

When plugins load successfully, they appear in the system initialization message. You can verify that your plugins are available:

```typescript TypeScript theme={null}
import { query } from "@anthropic-ai/claude-agent-sdk";

for await (const message of query({
  prompt: "Hello",
  options: {
    plugins: [{ type: "local", path: "./my-plugin" }]
  }
})) {
  if (message.type === "system" && message.subtype === "init") {
    // Check loaded plugins
    console.log("Plugins:", message.plugins);
    // Example: [{ name: "my-plugin", path: "/absolute/path/to/my-plugin" }]

    // Plugin skills appear with the plugin name as a prefix
    console.log("Skills:", message.skills);
    // Example: ["my-plugin:greet"]

    // Plugin commands use the same prefix, and skills appear here too
    console.log("Commands:", message.slash_commands);
    // Example: ["compact", "context", "my-plugin:custom-command", "my-plugin:greet"]
  }
}
```

```python Python theme={null}
import asyncio
from claude_agent_sdk import query, ClaudeAgentOptions, SystemMessage


async def main():
    async for message in query(
        prompt="Hello",
        options=ClaudeAgentOptions(
            plugins=[{"type": "local", "path": "./my-plugin"}]
        ),
    ):
        if isinstance(message, SystemMessage) and message.subtype == "init":
            # Check loaded plugins
            print("Plugins:", message.data.get("plugins"))
            # Example: [{"name": "my-plugin", "path": "/absolute/path/to/my-plugin"}]

            # Plugin skills appear with the plugin name as a prefix
            print("Skills:", message.data.get("skills"))
            # Example: ["my-plugin:greet"]

            # Plugin commands use the same prefix, and skills appear here too
            print("Commands:", message.data.get("slash_commands"))
            # Example: ["compact", "context", "my-plugin:custom-command", "my-plugin:greet"]


asyncio.run(main())
```

## Use plugin skills

Skills from plugins are automatically namespaced with the plugin name to avoid conflicts. To invoke one directly, send `/plugin-name:skill-name` as the prompt.

```typescript TypeScript theme={null}
import { query } from "@anthropic-ai/claude-agent-sdk";

// Load a plugin with a custom /greet skill
for await (const message of query({
  prompt: "/my-plugin:greet", // Use plugin skill with namespace
  options: {
    plugins: [{ type: "local", path: "./my-plugin" }]
  }
})) {
  // Claude executes the custom greeting skill from the plugin
  if (message.type === "assistant") {
    console.log(message.message.content);
  }
}
```

```python Python theme={null}
import asyncio
from claude_agent_sdk import query, ClaudeAgentOptions, AssistantMessage, TextBlock


async def main():
    # Load a plugin with a custom /greet skill
    async for message in query(
        prompt="/my-plugin:greet",  # Use plugin skill with namespace
        options=ClaudeAgentOptions(
            plugins=[{"type": "local", "path": "./my-plugin"}]
        ),
    ):
        # Claude executes the custom greeting skill from the plugin
        if isinstance(message, AssistantMessage):
            for block in message.content:
                if isinstance(block, TextBlock):
                    print(f"Claude: {block.text}")


asyncio.run(main())
```

> [!NOTE]
>
> If you installed a plugin via the CLI (for example, `/plugin install my-plugin@marketplace`), you can still use it in the SDK by providing its installation path. Check `~/.claude/plugins/` for CLI-installed plugins.

## Complete example

Here's a full example demonstrating plugin loading and usage:

```typescript TypeScript theme={null}
import { query } from "@anthropic-ai/claude-agent-sdk";
import { fileURLToPath } from "node:url";

async function runWithPlugin() {
  const pluginPath = fileURLToPath(new URL("./plugins/my-plugin", import.meta.url));

  console.log("Loading plugin from:", pluginPath);

  for await (const message of query({
    prompt: "What custom commands do you have available?",
    options: {
      plugins: [{ type: "local", path: pluginPath }],
      maxTurns: 3
    }
  })) {
    if (message.type === "system" && message.subtype === "init") {
      console.log("Loaded plugins:", message.plugins);
      console.log("Available skills:", message.skills);
      console.log("Available commands:", message.slash_commands);
    }

    if (message.type === "assistant") {
      console.log("Assistant:", message.message.content);
    }
  }
}

runWithPlugin().catch(console.error);
```

```python Python theme={null}
#!/usr/bin/env python3
"""Example demonstrating how to use plugins with the Agent SDK."""

import asyncio
from pathlib import Path

from claude_agent_sdk import (
    AssistantMessage,
    ClaudeAgentOptions,
    SystemMessage,
    TextBlock,
    query,
)


async def run_with_plugin():
    """Example using a custom plugin."""
    plugin_path = Path(__file__).parent / "plugins" / "my-plugin"

    print(f"Loading plugin from: {plugin_path}")

    options = ClaudeAgentOptions(
        plugins=[{"type": "local", "path": str(plugin_path)}],
        max_turns=3,
    )

    async for message in query(
        prompt="What custom commands do you have available?", options=options
    ):
        if isinstance(message, SystemMessage) and message.subtype == "init":
            print(f"Loaded plugins: {message.data.get('plugins')}")
            print(f"Available skills: {message.data.get('skills')}")
            print(f"Available commands: {message.data.get('slash_commands')}")

        if isinstance(message, AssistantMessage):
            for block in message.content:
                if isinstance(block, TextBlock):
                    print(f"Assistant: {block.text}")


if __name__ == "__main__":
    asyncio.run(run_with_plugin())
```

## Plugin structure reference

A plugin directory typically contains a `.claude-plugin/plugin.json` manifest file. The manifest is optional. When omitted, Claude Code auto-discovers components from the directory layout. The directory can include:

```text theme={null}
my-plugin/
├── .claude-plugin/
│   └── plugin.json          # Plugin manifest (optional, components auto-discovered without it)
├── skills/                   # Agent Skills (invoked autonomously or via /plugin-name:skill-name)
│   └── my-skill/
│       └── SKILL.md
├── commands/                 # Skills as flat .md files
│   └── custom-cmd.md
├── agents/                   # Custom agents
│   └── specialist.md
├── hooks/                    # Event handlers
│   └── hooks.json
└── .mcp.json                # MCP server definitions
```

> [!NOTE]
>
> The `commands/` directory holds skills as flat Markdown files. Use `skills/` for new plugins. Claude Code supports both locations.

## Multiple plugin sources

Combine plugins from different locations:

```typescript theme={null}
import * as os from "node:os";
import * as path from "node:path";

plugins: [
  { type: "local", path: "./local-plugin" },
  {
    type: "local",
    path: path.join(os.homedir(), ".claude", "custom-plugins", "shared-plugin")
  }
];
```

> [!NOTE]
>
> The SDK doesn't expand tilde paths like `~/plugins`. If a plugin path doesn't exist, the SDK skips that plugin and the session continues, so check the `plugins` list in the init message to confirm each plugin loaded.

## Troubleshooting

### Plugin not loading

If your plugin doesn't appear in the init message's `plugins` list, check its [`plugin_errors`](/docs/en/agent-sdk/typescript#sdksystemmessage) field for the reason, then work through these checks:

1. **Check the path**: ensure the path points to the plugin root directory, the parent of `skills/`, `agents/`, `hooks/`, `commands/`, or `.claude-plugin/`
2. **Validate plugin.json**: if your plugin includes a manifest, ensure it has valid JSON syntax
3. **Check file permissions**: ensure the plugin directory is readable
4. **Confirm the directory exists**: the SDK skips a nonexistent path, and the plugin doesn't appear in the init message's `plugins` list

### Skills not appearing

If plugin skills don't work:

1. **Use the namespace**: invoke plugin skills as `/plugin-name:skill-name`
2. **Check init message**: verify the skill appears in the `skills` list with the correct namespace
3. **Validate skill files**: ensure each skill has a `SKILL.md` file in its own subdirectory under `skills/`, for example `skills/my-skill/SKILL.md`

## See also

* [Plugins](/docs/en/plugins/overview) - Complete plugin development guide
* [Plugins reference](/docs/en/plugins/manifest-reference) - Technical specifications
* [Commands](/docs/en/agent-sdk/skills#dispatch-commands-by-name) - Dispatching commands in the SDK
* [Subagents](/docs/en/agent-sdk/subagents) - Working with specialized agents
* [Skills](/docs/en/agent-sdk/skills) - Using Agent Skills