# Agent SDK reference - Python
Source: https://code.claude.com/docs/en/agent-sdk/python

Complete API reference for the Python Agent SDK, including all functions, types, and classes.

## Installation

Install the package into a virtual environment. On recent Debian, Ubuntu, and Homebrew Python installs, running `pip install` against system Python fails with `error: externally-managed-environment`.

```bash theme={null}
python3 -m venv .venv
source .venv/bin/activate
pip install claude-agent-sdk
```

For uv, Windows PowerShell, and API key setup, see [Setup in the Agent SDK quickstart](/docs/en/agent-sdk/quickstart#setup).

## Choosing between `query()` and `ClaudeSDKClient`

The Python SDK provides two ways to interact with Claude Code:

| Feature | `query()` | `ClaudeSDKClient` |
| :- | :- | :- |
| **Session** | Creates a new session by default | Reuses same session |
| **Conversation** | Single exchange | Multiple exchanges in same context |
| **Connection** | Managed automatically | Manual control |
| **Streaming Input** | ✅ Supported | ✅ Supported |
| **Interrupts** | ❌ Not supported | ✅ Supported |
| **Hooks** | ✅ Supported | ✅ Supported |
| **Custom Tools** | ✅ Supported | ✅ Supported |
| **Continue Chat** | Manual via `continue_conversation` or `resume` | ✅ Automatic |
| **Use Case** | One-off tasks | Continuous conversations |

Use `ClaudeSDKClient` for interactive applications such as chat interfaces, or when the next action depends on Claude's response.

## Functions

> [!NOTE]
>
> Signature blocks and bare `async for` / `async with` fragments on this page are illustrative. To run them, wrap the body in `async def main(): ...` and call `asyncio.run(main())`.

### `query()`

Starts a new conversation on each call unless you pass `continue_conversation=True` or `resume` in [`ClaudeAgentOptions`](#claudeagentoptions). Returns an async iterator that yields messages as they arrive. See [Sessions](/docs/en/agent-sdk/sessions).

```python theme={null}
async def query(
    *,
    prompt: str | AsyncIterable[dict[str, Any]],
    options: ClaudeAgentOptions | None = None,
    transport: Transport | None = None
) -> AsyncIterator[Message]
```

#### Parameters

| Parameter | Type | Description |
| :- | :- | :- |
| `prompt` | `str \| AsyncIterable[dict]` | The input prompt as a string or async iterable for streaming mode |
| `options` | `ClaudeAgentOptions \| None` | Optional configuration object (defaults to `ClaudeAgentOptions()` if None) |
| `transport` | `Transport \| None` | Optional custom transport for communicating with the CLI process |

#### Returns

Returns an `AsyncIterator[Message]` that yields messages from the conversation.

#### Example - With options

```python theme={null}
import asyncio
from claude_agent_sdk import query, ClaudeAgentOptions


async def main():
    options = ClaudeAgentOptions(
        system_prompt="You are an expert Python developer",
        permission_mode="acceptEdits",
    )

    async for message in query(prompt="Create a Python web server", options=options):
        print(message)


asyncio.run(main())
```

### `tool()`

Decorator for defining MCP tools with type safety.

```python theme={null}
def tool(
    name: str,
    description: str,
    input_schema: type | dict[str, Any],
    annotations: ToolAnnotations | None = None
) -> Callable[[Callable[[Any], Awaitable[dict[str, Any]]]], SdkMcpTool[Any]]
```

#### Parameters

| Parameter | Type | Description |
| :- | :- | :- |
| `name` | `str` | Unique identifier for the tool |
| `description` | `str` | Human-readable description of what the tool does |
| `input_schema` | `type \| dict[str, Any]` | Schema defining the tool's input parameters. See [Input schema options](#input-schema-options) |
| `annotations` | [`ToolAnnotations`](#toolannotations)` \| None` | Optional MCP tool annotations providing behavioral hints to clients |

#### Input schema options

1. **Simple type mapping** (recommended):

   ```python theme={null}
   {"text": str, "count": int, "enabled": bool}
   ```

2. **JSON Schema format** (for complex validation):
   ```python theme={null}
   {
       "type": "object",
       "properties": {
           "text": {"type": "string"},
           "count": {"type": "integer", "minimum": 0},
       },
       "required": ["text"],
   }
   ```

3. **TypedDict class**: a typed schema whose `NotRequired` keys are left out of `required`.

   * **Python 3.11 and later**: import `TypedDict` and `NotRequired` from `typing`.
   * **Python 3.10**: `typing` has no `NotRequired`. Import `TypedDict` and `NotRequired` from `typing_extensions`, which the SDK installs on Python 3.10.

   ```python theme={null}
   from typing import Annotated, Any, NotRequired, TypedDict
   from claude_agent_sdk import tool


   class ForecastArgs(TypedDict):
       latitude: Annotated[float, "Latitude coordinate"]
       hours: NotRequired[Annotated[int, "How many hours of forecast to return"]]


   @tool("get_forecast", "Get the hourly forecast for a location", ForecastArgs)
   async def get_forecast(args: dict[str, Any]) -> dict[str, Any]:
       hours = args.get("hours", 12)
       return {"content": [{"type": "text", "text": f"{hours}-hour forecast for {args['latitude']}"}]}
   ```

In the simple mapping and TypedDict forms, wrap a type in `Annotated[type, "description"]` to set the field's description.

#### Returns

A decorator function that wraps the tool implementation and returns an `SdkMcpTool` instance.

#### Example

```python theme={null}
from claude_agent_sdk import tool
from typing import Any


@tool("greet", "Greet a user", {"name": str})
async def greet(args: dict[str, Any]) -> dict[str, Any]:
    return {"content": [{"type": "text", "text": f"Hello, {args['name']}!"}]}
```

#### `ToolAnnotations`

Behavioral hints for a tool, passed as the `annotations` argument of [`tool()`](#tool). This class extends the MCP SDK's `mcp.types.ToolAnnotations` with a `maxResultSizeChars` field. The Agent SDK accepts annotations of either type.

On the Agent SDK's class, each hint has a camelCase and a snake_case spelling:

* **To set a hint**: use either spelling. `ToolAnnotations(readOnlyHint=True)` and `ToolAnnotations(read_only_hint=True)` are equivalent.
* **To read a hint back**: match your installed `mcp` version. Use `.readOnlyHint` on 1.x or `.read_only_hint` on 2.x. `.maxResultSizeChars` works on both.

The snake_case names and the typed `maxResultSizeChars` field require Python Agent SDK 0.2.140 or later. On versions 0.1.55 through 0.2.139 you can still pass `maxResultSizeChars` as a keyword argument.

All fields are optional. Clients shouldn't rely on the hints for security decisions.

| Field | Type | Default | Description |
| :- | :- | :- | :- |
| `title` | `str \| None` | `None` | Human-readable title for the tool |
| `readOnlyHint` | `bool \| None` | `False` | If `True`, the tool does not modify its environment |
| `destructiveHint` | `bool \| None` | `True` | If `True`, the tool may perform destructive updates (only meaningful when `readOnlyHint` is `False`) |
| `idempotentHint` | `bool \| None` | `False` | If `True`, repeated calls with the same arguments have no additional effect (only meaningful when `readOnlyHint` is `False`) |
| `openWorldHint` | `bool \| None` | `True` | If `True`, the tool interacts with external entities (for example, web search). If `False`, the tool's domain is closed (for example, a memory tool) |
| `maxResultSizeChars` | `int \| None` | `None` | Number of characters up to which Claude Code keeps this tool's text result inline in the conversation instead of saving it to a file, up to 500,000. Results that contain images aren't affected. See [Raise the limit for a specific tool](/docs/en/mcp#raise-the-limit-for-a-specific-tool) |

This example marks a search tool as read-only and as interacting with external entities:

```python theme={null}
from claude_agent_sdk import tool, ToolAnnotations
from typing import Any


@tool(
    "search",
    "Search the web",
    {"query": str},
    annotations=ToolAnnotations(readOnlyHint=True, openWorldHint=True),
)
async def search(args: dict[str, Any]) -> dict[str, Any]:
    return {"content": [{"type": "text", "text": f"Results for: {args['query']}"}]}
```

### `create_sdk_mcp_server()`

Create an in-process MCP server that runs within your Python application.

```python theme={null}
def create_sdk_mcp_server(
    name: str,
    version: str = "1.0.0",
    tools: list[SdkMcpTool[Any]] | None = None
) -> McpSdkServerConfig
```

#### Parameters

| Parameter | Type | Default | Description |
| :- | :- | :- | :- |
| `name` | `str` | - | Unique identifier for the server |
| `version` | `str` | `"1.0.0"` | Server version string |
| `tools` | `list[SdkMcpTool[Any]] \| None` | `None` | List of tool functions created with `@tool` decorator |

#### Returns

Returns an `McpSdkServerConfig` object that can be passed to `ClaudeAgentOptions.mcp_servers`.

#### Example

```python theme={null}
from claude_agent_sdk import tool, create_sdk_mcp_server, ClaudeAgentOptions


@tool("add", "Add two numbers", {"a": float, "b": float})
async def add(args):
    return {"content": [{"type": "text", "text": f"Sum: {args['a'] + args['b']}"}]}


@tool("multiply", "Multiply two numbers", {"a": float, "b": float})
async def multiply(args):
    return {"content": [{"type": "text", "text": f"Product: {args['a'] * args['b']}"}]}


calculator = create_sdk_mcp_server(
    name="calculator",
    version="2.0.0",
    tools=[add, multiply],  # Pass decorated functions
)

# Use with Claude
options = ClaudeAgentOptions(
    mcp_servers={"calc": calculator},
    allowed_tools=["mcp__calc__add", "mcp__calc__multiply"],
)
```

### `list_sessions()`

Lists past sessions with metadata. Filter by project directory or list sessions across all projects. Synchronous; returns immediately.

```python theme={null}
def list_sessions(
    directory: str | None = None,
    limit: int | None = None,
    offset: int = 0,
    include_worktrees: bool = True
) -> list[SDKSessionInfo]
```

#### Parameters

| Parameter | Type | Default | Description |
| :- | :- | :- | :- |
| `directory` | `str \| None` | `None` | Directory to list sessions for. When omitted, returns sessions across all projects |
| `limit` | `int \| None` | `None` | Maximum number of sessions to return |
| `offset` | `int` | `0` | Number of sessions to skip from the start of the sorted results. Use with `limit` for pagination |
| `include_worktrees` | `bool` | `True` | When `directory` is inside a git repository, include sessions from all worktree paths |

#### Return type: `SDKSessionInfo`

| Property | Type | Description |
| :- | :- | :- |
| `session_id` | `str` | Unique session identifier |
| `summary` | `str` | Display title: custom title, most recent prompt, auto-generated summary, or first prompt |
| `last_modified` | `int` | Last modified time in milliseconds since epoch |
| `file_size` | `int \| None` | Session file size in bytes (`None` for remote storage backends) |
| `custom_title` | `str \| None` | Session title: the user-set title, or the auto-generated title when none is set |
| `first_prompt` | `str \| None` | First meaningful user prompt in the session |
| `git_branch` | `str \| None` | Git branch at the end of the session |
| `cwd` | `str \| None` | Working directory for the session |
| `tag` | `str \| None` | User-set session tag (see [`tag_session()`](#tag_session)) |
| `created_at` | `int \| None` | Session creation time in milliseconds since epoch |

#### Example

Print the 10 most recent sessions for a project. Results are sorted by `last_modified` descending, so the first item is the newest. Omit `directory` to search across all projects.

```python theme={null}
from claude_agent_sdk import list_sessions

for session in list_sessions(directory="/path/to/project", limit=10):
    print(f"{session.summary} ({session.session_id})")
```

### `get_session_messages()`

Retrieves messages from a past session. Synchronous; returns immediately.

```python theme={null}
def get_session_messages(
    session_id: str,
    directory: str | None = None,
    limit: int | None = None,
    offset: int = 0
) -> list[SessionMessage]
```

#### Parameters

| Parameter | Type | Default | Description |
| :- | :- | :- | :- |
| `session_id` | `str` | required | The session ID to retrieve messages for |
| `directory` | `str \| None` | `None` | Project directory to look in. When omitted, searches all projects |
| `limit` | `int \| None` | `None` | Maximum number of messages to return |
| `offset` | `int` | `0` | Number of messages to skip from the start |

#### Return type: `SessionMessage`

| Property | Type | Description |
| :- | :- | :- |
| `type` | `Literal["user", "assistant"]` | Message role |
| `uuid` | `str` | Unique message identifier |
| `session_id` | `str` | Session identifier |
| `message` | `Any` | Raw message content |
| `parent_tool_use_id` | `str \| None` | For subagent messages, the id of the spawning `Agent` tool-use block. `None` for main-session messages and older sessions |
| `parent_agent_id` | `str \| None` | For messages from a [nested subagent](/docs/en/sub-agents#let-subagents-spawn-their-own-subagents), the agent id of the parent subagent. `None` for main-session messages, top-level subagent messages, and older sessions. Requires Python Agent SDK 0.2.140 or later |

#### Example

```python theme={null}
from claude_agent_sdk import list_sessions, get_session_messages

sessions = list_sessions(limit=1)
if sessions:
    messages = get_session_messages(sessions[0].session_id)
    for msg in messages:
        print(f"[{msg.type}] {msg.uuid}")
```

### `get_session_info()`

Reads metadata for a single session by ID without scanning the full project directory. Synchronous; returns immediately.

```python theme={null}
def get_session_info(
    session_id: str,
    directory: str | None = None,
) -> SDKSessionInfo | None
```

#### Parameters

| Parameter | Type | Default | Description |
| :- | :- | :- | :- |
| `session_id` | `str` | required | UUID of the session to look up |
| `directory` | `str \| None` | `None` | Project directory path. When omitted, searches all project directories |

Returns [`SDKSessionInfo`](#return-type-sdksessioninfo), or `None` if the session is not found.

#### Example

Look up a single session's metadata without scanning the project directory. Useful when you already have a session ID from a previous run.

```python theme={null}
from claude_agent_sdk import get_session_info

info = get_session_info("550e8400-e29b-41d4-a716-446655440000")
if info:
    print(f"{info.summary} (branch: {info.git_branch}, tag: {info.tag})")
```

### `rename_session()`

Renames a session by appending a custom-title entry. Repeated calls are safe; the most recent title wins. Synchronous.

```python theme={null}
def rename_session(
    session_id: str,
    title: str,
    directory: str | None = None,
) -> None
```

#### Parameters

| Parameter | Type | Default | Description |
| :- | :- | :- | :- |
| `session_id` | `str` | required | UUID of the session to rename |
| `title` | `str` | required | New title. Must be non-empty after stripping whitespace |
| `directory` | `str \| None` | `None` | Project directory path. When omitted, searches all project directories |

Raises `ValueError` if `session_id` is not a valid UUID or `title` is empty; `FileNotFoundError` if the session cannot be found.

#### Example

Rename the most recent session so it's easier to find later. The new title appears in [`SDKSessionInfo.custom_title`](#return-type-sdksessioninfo) on subsequent reads.

```python theme={null}
from claude_agent_sdk import list_sessions, rename_session

sessions = list_sessions(directory="/path/to/project", limit=1)
if sessions:
    rename_session(sessions[0].session_id, "Refactor auth module")
```

### `tag_session()`

Tags a session. Pass `None` to clear the tag. Repeated calls are safe; the most recent tag wins. Synchronous.

```python theme={null}
def tag_session(
    session_id: str,
    tag: str | None,
    directory: str | None = None,
) -> None
```

#### Parameters

| Parameter | Type | Default | Description |
| :- | :- | :- | :- |
| `session_id` | `str` | required | UUID of the session to tag |
| `tag` | `str \| None` | required | Tag string, or `None` to clear. Unicode-sanitized before storing |
| `directory` | `str \| None` | `None` | Project directory path. When omitted, searches all project directories |

Raises `ValueError` if `session_id` is not a valid UUID or `tag` is empty after sanitization; `FileNotFoundError` if the session cannot be found.

#### Example

Tag a session, then filter by that tag on a later read. Pass `None` to clear an existing tag.

```python theme={null}
from claude_agent_sdk import list_sessions, tag_session

# Tag the most recent session
sessions = list_sessions(directory="/path/to/project", limit=1)
if sessions:
    tag_session(sessions[0].session_id, "needs-review")

# Later: find all sessions with that tag
for session in list_sessions(directory="/path/to/project"):
    if session.tag == "needs-review":
        print(session.summary)
```

### `fork_session()`

Copies a session's transcript into a new session so you can take the conversation in another direction while the original stays unchanged. To branch from an earlier point in the conversation, pass `up_to_message_id`. Synchronous.

```python theme={null}
def fork_session(
    session_id: str,
    directory: str | None = None,
    up_to_message_id: str | None = None,
    title: str | None = None,
) -> ForkSessionResult
```

#### Parameters

| Parameter | Type | Default | Description |
| :- | :- | :- | :- |
| `session_id` | `str` | required | UUID of the session to fork |
| `directory` | `str \| None` | `None` | Project directory path. When omitted, searches all project directories |
| `up_to_message_id` | `str \| None` | `None` | Copy the transcript up to and including the message with this UUID, such as a `uuid` from [`get_session_messages()`](#get_session_messages). When omitted, copies the whole transcript |
| `title` | `str \| None` | `None` | Title for the fork. When omitted, the SDK derives one from the original session, followed by `(fork)` |

Returns a `ForkSessionResult` whose `session_id` is the new session's UUID. Pass it as [`resume`](#claudeagentoptions) to continue the fork. The fork doesn't include the original session's [file checkpoints](/docs/en/agent-sdk/file-checkpointing), so you can't rewind it to a checkpoint captured before the fork.

`fork_session()` raises:

* `ValueError`: `session_id` or `up_to_message_id` is not a valid UUID
* `ValueError`: the session has no messages, or `up_to_message_id` matches no message in the transcript
* `FileNotFoundError`: the session cannot be found

#### Example

Fork the most recent session under a new title, then resume the fork. The original session keeps its own history.

```python theme={null}
from claude_agent_sdk import fork_session, list_sessions

sessions = list_sessions(directory="/path/to/project", limit=1)
if sessions:
    forked = fork_session(sessions[0].session_id, title="Try the OAuth approach")
    print(forked.session_id)  # pass as ClaudeAgentOptions(resume=...) to continue the fork
```

## Classes

### `ClaudeSDKClient`

**Maintains a conversation session across multiple exchanges.** This is the Python equivalent of how the TypeScript SDK's `query()` function works internally - it creates a client object that can continue conversations. See the [comparison with `query()`](#choosing-between-query-and-claudesdkclient).

```python theme={null}
class ClaudeSDKClient:
    def __init__(self, options: ClaudeAgentOptions | None = None, transport: Transport | None = None)
    async def connect(self, prompt: str | AsyncIterable[dict] | None = None) -> None
    async def query(self, prompt: str | AsyncIterable[dict], session_id: str = "default") -> None
    async def receive_messages(self) -> AsyncIterator[Message]
    async def receive_response(self) -> AsyncIterator[Message]
    async def interrupt(self) -> None
    async def set_permission_mode(self, mode: PermissionMode) -> None
    async def set_model(self, model: str | None = None) -> None
    async def rewind_files(self, user_message_id: str) -> None
    async def get_mcp_status(self) -> McpStatusResponse
    async def get_context_usage(self) -> ContextUsageResponse
    async def reconnect_mcp_server(self, server_name: str) -> None
    async def toggle_mcp_server(self, server_name: str, enabled: bool) -> None
    async def stop_task(self, task_id: str) -> None
    async def get_server_info(self) -> dict[str, Any] | None
    async def disconnect(self) -> None
```

#### Methods

| Method | Description |
| :- | :- |
| `__init__(options)` | Initialize the client with optional configuration |
| `connect(prompt)` | Connect to Claude with an optional initial prompt or message stream |
| `query(prompt, session_id)` | Send a new request in streaming mode |
| `receive_messages()` | Receive all messages from Claude as an async iterator |
| `receive_response()` | Receive messages until and including a ResultMessage |
| `interrupt()` | Send interrupt signal (only works in streaming mode) |
| `set_permission_mode(mode)` | Change the permission mode for the current session |
| `set_model(model)` | Change the model for the current session. Pass `None` to reset to [Claude Code's default model](/docs/en/model-config). A session in `auto` mode [changes to `default` mode](/docs/en/agent-sdk/permissions#auto-mode-auto) if the new model doesn't support auto mode |
| `rewind_files(user_message_id)` | Restore files to their state at the specified user message. Requires `enable_file_checkpointing=True`. See [File checkpointing](/docs/en/agent-sdk/file-checkpointing) |
| `get_mcp_status()` | Get the status of all configured MCP servers. Returns [`McpStatusResponse`](#mcpstatusresponse) |
| `get_context_usage()` | Get a breakdown of context window usage by category, skill, and tool. Includes the data `/context` shows in an interactive session. Returns [`ContextUsageResponse`](#contextusageresponse). To compute the breakdown, Claude Code makes several token-counting API requests that don't appear in the message stream; see [how these requests are handled](#contextusageresponse) |
| `reconnect_mcp_server(server_name)` | Retry connecting to an MCP server that failed or was disconnected |
| `toggle_mcp_server(server_name, enabled)` | Enable or disable an MCP server mid-session. Disabling a stdio, SSE, or HTTP server removes its tools and [saves your choice for the project](/docs/en/mcp#disable-a-server-without-removing-it) |
| `stop_task(task_id)` | Stop a running background task. A [`TaskNotificationMessage`](#tasknotificationmessage) with status `"stopped"` follows in the message stream |
| `get_server_info()` | Get the server's initialization info, including available commands and output styles |
| `disconnect()` | Disconnect from Claude |

#### Context Manager Support

The client can be used as an async context manager for automatic connection management:

```python theme={null}
import asyncio
from claude_agent_sdk import ClaudeSDKClient


async def main():
    async with ClaudeSDKClient() as client:
        await client.query("Hello Claude")
        async for message in client.receive_response():
            print(message)


asyncio.run(main())
```

> **Important:** When iterating over messages, avoid using `break` to exit early as this can cause asyncio cleanup issues. Instead, let the iteration complete naturally or use flags to track when you've found what you need.

#### Example - Continuing a conversation

```python theme={null}
import asyncio
from claude_agent_sdk import ClaudeSDKClient, AssistantMessage, TextBlock, ResultMessage


async def main():
    async with ClaudeSDKClient() as client:
        # First question
        await client.query("What's the capital of France?")

        # Process response
        async for message in client.receive_response():
            if isinstance(message, AssistantMessage):
                for block in message.content:
                    if isinstance(block, TextBlock):
                        print(f"Claude: {block.text}")

        # Follow-up question - the session retains the previous context
        await client.query("What's the population of that city?")

        async for message in client.receive_response():
            if isinstance(message, AssistantMessage):
                for block in message.content:
                    if isinstance(block, TextBlock):
                        print(f"Claude: {block.text}")

        # Another follow-up - still in the same conversation
        await client.query("What are some famous landmarks there?")

        async for message in client.receive_response():
            if isinstance(message, AssistantMessage):
                for block in message.content:
                    if isinstance(block, TextBlock):
                        print(f"Claude: {block.text}")


asyncio.run(main())
```

#### Example - Streaming input with ClaudeSDKClient

`query()` also accepts an async iterable of user message dicts, so you can assemble the prompt at send time or include content blocks such as images. Claude Code starts responding to the first yielded message as soon as it arrives, without waiting for the iterable to finish, and `receive_response()` stops at the `ResultMessage` that ends that response. Put everything Claude should read before answering into one message, as this generator does, and pair each `query()` call with its own `receive_response()` loop.

```python theme={null}
import asyncio
from claude_agent_sdk import ClaudeSDKClient


async def message_stream():
    """Assemble the prompt at send time and yield it as one user message."""
    readings = {"Temperature": "25°C", "Humidity": "60%"}
    data = ", ".join(f"{name}: {value}" for name, value in readings.items())
    yield {
        "type": "user",
        "message": {
            "role": "user",
            "content": f"Analyze the following sensor data and describe any patterns you see: {data}",
        },
    }


async def main():
    async with ClaudeSDKClient() as client:
        # Stream input to Claude
        await client.query(message_stream())

        # Process response
        async for message in client.receive_response():
            print(message)

        # Follow-up in same session
        await client.query("Should we be concerned about these readings?")

        async for message in client.receive_response():
            print(message)


asyncio.run(main())
```

#### Example - Using interrupts

```python theme={null}
import asyncio
from claude_agent_sdk import ClaudeSDKClient, ClaudeAgentOptions, ResultMessage


async def interruptible_task():
    options = ClaudeAgentOptions(allowed_tools=["Bash"], permission_mode="acceptEdits")

    async with ClaudeSDKClient(options=options) as client:
        # Start a long-running task
        await client.query("Count from 1 to 100 slowly, using the bash sleep command")

        # Let it run for a bit
        await asyncio.sleep(2)

        # Interrupt the task
        await client.interrupt()
        print("Task interrupted!")

        # Drain the interrupted task's messages (including its ResultMessage)
        async for message in client.receive_response():
            if isinstance(message, ResultMessage):
                print(f"Interrupted task: terminal_reason={message.terminal_reason!r}")
                # terminal_reason is "aborted_streaming" or "aborted_tools"
                # for interrupted turns

        # Send a new command
        await client.query("Just say hello instead")

        # Now receive the new response
        async for message in client.receive_response():
            if isinstance(message, ResultMessage) and message.subtype == "success":
                print(f"New result: {message.result}")


asyncio.run(interruptible_task())
```

> [!NOTE]
>
> **Buffer behavior after interrupt:** `interrupt()` sends a stop signal but does not clear the message buffer. Messages already produced by the interrupted task, including its `ResultMessage`, remain in the stream. You must drain them with `receive_response()` before reading the response to a new query. If you send a new query immediately after `interrupt()` and call `receive_response()` only once, you'll receive the interrupted task's messages, not the new query's response.

#### Example - Advanced permission control

```python theme={null}
import asyncio
from claude_agent_sdk import ClaudeSDKClient, ClaudeAgentOptions
from claude_agent_sdk.types import (
    PermissionResultAllow,
    PermissionResultDeny,
    ToolPermissionContext,
)


async def custom_permission_handler(
    tool_name: str, input_data: dict, context: ToolPermissionContext
) -> PermissionResultAllow | PermissionResultDeny:
    """Custom logic for tool permissions."""

    # Block Write and Edit calls under /system/
    if tool_name in ["Write", "Edit"] and input_data.get("file_path", "").startswith("/system/"):
        return PermissionResultDeny(
            message="System directory write not allowed", interrupt=True
        )

    # Redirect sensitive file operations
    if tool_name in ["Write", "Edit"] and "config" in input_data.get("file_path", ""):
        safe_path = f"./sandbox/{input_data['file_path']}"
        return PermissionResultAllow(
            updated_input={**input_data, "file_path": safe_path}
        )

    # Allow everything else
    return PermissionResultAllow(updated_input=input_data)


async def main():
    # Don't also list the gated tools in allowed_tools: allow rules approve calls before can_use_tool runs
    options = ClaudeAgentOptions(can_use_tool=custom_permission_handler)

    async with ClaudeSDKClient(options=options) as client:
        await client.query("Update the system config file")

        async for message in client.receive_response():
            # Will use sandbox path instead
            print(message)


asyncio.run(main())
```

## Types

> [!NOTE]
>
> **`@dataclass` vs `TypedDict`:** This SDK uses two kinds of types. Classes decorated with `@dataclass` (such as `ResultMessage`, `AgentDefinition`, `TextBlock`) are object instances at runtime and support attribute access: `msg.result`. Classes defined with `TypedDict` (such as `ThinkingConfigEnabled`, `McpStdioServerConfig`, `SyncHookJSONOutput`) are **plain dicts at runtime** and require key access: `config["budget_tokens"]`, not `config.budget_tokens`. The `ClassName(field=value)` call syntax works for both, but only dataclasses produce objects with attributes.

### `SdkMcpTool`

Definition for an SDK MCP tool created with the `@tool` decorator.

```python theme={null}
@dataclass
class SdkMcpTool(Generic[T]):
    name: str
    description: str
    input_schema: type[T] | dict[str, Any]
    handler: Callable[[T], Awaitable[dict[str, Any]]]
    annotations: ToolAnnotations | None = None
```

| Property | Type | Description |
| :- | :- | :- |
| `name` | `str` | Unique identifier for the tool |
| `description` | `str` | Human-readable description |
| `input_schema` | `type[T] \| dict[str, Any]` | Schema for input validation |
| `handler` | `Callable[[T], Awaitable[dict[str, Any]]]` | Async function that handles tool execution |
| `annotations` | [`ToolAnnotations`](#toolannotations)` \| None` | Optional tool annotations (for example `readOnlyHint`, `destructiveHint`, `openWorldHint`, `maxResultSizeChars`) |

### `Transport`

Abstract base class for custom transport implementations. Use this to communicate with the Claude process over a custom channel (for example, a remote connection instead of a local subprocess).

> [!WARNING]
>
> This is a low-level internal API. The interface may change in future releases. Custom implementations must be updated to match any interface changes.

```python theme={null}
from abc import ABC, abstractmethod
from collections.abc import AsyncIterator
from typing import Any


class Transport(ABC):
    @abstractmethod
    async def connect(self) -> None: ...

    @abstractmethod
    async def write(self, data: str) -> None: ...

    @abstractmethod
    def read_messages(self) -> AsyncIterator[dict[str, Any]]: ...

    @abstractmethod
    async def close(self) -> None: ...

    @abstractmethod
    def is_ready(self) -> bool: ...

    @abstractmethod
    async def end_input(self) -> None: ...
```

| Method | Description |
| :- | :- |
| `connect()` | Connect the transport and prepare for communication |
| `write(data)` | Write raw data (JSON + newline) to the transport |
| `read_messages()` | Async iterator that yields parsed JSON messages |
| `close()` | Close the connection and clean up resources |
| `is_ready()` | Returns `True` if the transport can send and receive |
| `end_input()` | Close the input stream (for example, close stdin for subprocess transports) |

Import: `from claude_agent_sdk import Transport`

### `ClaudeAgentOptions`

Configuration dataclass for Claude Code queries.

```python theme={null}
@dataclass
class ClaudeAgentOptions:
    tools: list[str] | ToolsPreset | None = None
    allowed_tools: list[str] = field(default_factory=list)
    system_prompt: str | SystemPromptPreset | SystemPromptCustom | SystemPromptFile | None = None
    mcp_servers: dict[str, McpServerConfig] | str | Path = field(default_factory=dict)
    strict_mcp_config: bool = False
    permission_mode: PermissionMode | None = None
    continue_conversation: bool = False
    resume: str | None = None
    session_id: str | None = None
    max_turns: int | None = None
    max_budget_usd: float | None = None
    disallowed_tools: list[str] = field(default_factory=list)
    model: str | None = None
    fallback_model: str | None = None
    betas: list[SdkBeta] = field(default_factory=list)
    output_format: dict[str, Any] | None = None
    permission_prompt_tool_name: str | None = None
    cwd: str | Path | None = None
    cli_path: str | Path | None = None
    settings: str | None = None
    add_dirs: list[str | Path] = field(default_factory=list)
    env: dict[str, str] = field(default_factory=dict)
    extra_args: dict[str, str | None] = field(default_factory=dict)
    max_buffer_size: int | None = None
    debug_stderr: Any = sys.stderr  # Deprecated
    stderr: Callable[[str], None] | None = None
    can_use_tool: CanUseTool | None = None
    hooks: dict[HookEvent, list[HookMatcher]] | None = None
    user: str | None = None
    include_partial_messages: bool = False
    include_hook_events: bool = False
    forward_subagent_text: bool = False
    verbatim_prompts: bool = False
    fork_session: bool = False
    resume_session_at: str | None = None
    resume_drops_turn: str | None = None
    agents: dict[str, AgentDefinition] | None = None
    setting_sources: list[SettingSource] | None = None
    skills: list[str] | Literal["all"] | None = None
    sandbox: SandboxSettings | None = None
    plugins: list[SdkPluginConfig] = field(default_factory=list)
    max_thinking_tokens: int | None = None  # Deprecated: use thinking instead
    thinking: ThinkingConfig | None = None
    effort: EffortLevel | None = None
    enable_file_checkpointing: bool = False
    session_store: SessionStore | None = None
    session_store_flush: SessionStoreFlushMode = "batched"
    load_timeout_ms: int = 60_000
    task_budget: TaskBudget | None = None
    client_app: str | None = None
    ask_when_auto_mode_cannot_check: bool = False
```

| Property | Type | Default | Description |
| :- | :- | :- | :- |
| `tools` | `list[str] \| ToolsPreset \| None` | `None` | Tools configuration. Use `{"type": "preset", "preset": "claude_code"}` for Claude Code's default tools |
| `allowed_tools` | `list[str]` | `[]` | Tools to auto-approve, apart from the [calls that still need approval](/docs/en/agent-sdk/permissions#calls-an-allow-rule-never-approves). Claude can still call the session's other tools, so use the `disallowed_tools` option to block one. If you name one of the [task-tracking tools](/docs/en/agent-sdk/todo-tracking#model-availability) here, Claude Code also opts the session in |
| `system_prompt` | `str \| SystemPromptPreset \| SystemPromptCustom \| SystemPromptFile \| None` | `None` | System prompt configuration. Pass a string for a custom prompt, `{"type": "preset", "preset": "claude_code"}` for Claude Code's system prompt with optional `"append"`, `{"type": "custom", "prompt": "..."}` for a custom prompt that can also set `"snapshot"`, or `{"type": "file", "path": "..."}` to load a large prompt from disk. See [`SystemPromptPreset`](#systempromptpreset), [`SystemPromptCustom`](#systempromptcustom), and [`SystemPromptFile`](#systempromptfile) |
| `mcp_servers` | `dict[str, McpServerConfig] \| str \| Path` | `{}` | MCP server configurations or path to config file |
| `strict_mcp_config` | `bool` | `False` | When `True`, use the servers passed in `mcp_servers` and ignore project `.mcp.json`, user settings, plugin-provided MCP servers, and [claude.ai connectors](/docs/en/mcp#use-mcp-servers-from-claude-ai). Maps to the CLI `--strict-mcp-config` flag |
| `permission_mode` | `PermissionMode \| None` | `None` | Permission mode for tool usage |
| `continue_conversation` | `bool` | `False` | Continue the most recent conversation |
| `resume` | `str \| None` | `None` | Session ID to resume |
| `session_id` | `str \| None` | `None` | Use a specific session ID instead of an auto-generated one. Must be a valid UUID. Can't be combined with `continue_conversation` or `resume` unless `fork_session` is also set |
| `max_turns` | `int \| None` | `None` | Maximum agentic [turns](/docs/en/agent-sdk/agent-loop#turns-and-messages) |
| `max_budget_usd` | `float \| None` | `None` | Stop the query when the client-side cost estimate reaches this USD value. The estimate can pass this value, so [leave headroom](/docs/en/agent-sdk/agent-loop#budget-headroom). Counts only the call's own spend; totals restored from a resumed session don't count. For accuracy caveats and reset behavior, see [Track cost and usage](/docs/en/agent-sdk/cost-tracking) |
| `disallowed_tools` | `list[str]` | `[]` | Tools to deny. A bare name such as `"Bash"` removes the tool from Claude's context. A scoped rule such as `"Bash(rm *)"` leaves the tool available and denies matching calls in every permission mode, including `bypassPermissions`, for the command [as written](/docs/en/permissions#bash-rule-limits). See [Permissions](/docs/en/agent-sdk/permissions#allow-and-deny-rules) |
| `enable_file_checkpointing` | `bool` | `False` | Enable file change tracking for rewinding. See [File checkpointing](/docs/en/agent-sdk/file-checkpointing) |
| `model` | `str \| None` | `None` | Claude model alias or full model name. See [accepted values and provider-specific IDs](/docs/en/model-config#available-models) |
| `fallback_model` | `str \| None` | `None` | Fallback model to use if the primary model fails. Accepts a comma-separated list. For guidance, see [Choose a model](/docs/en/agent-sdk/configuration#choose-a-model) |
| `betas` | `list[SdkBeta]` | `[]` | Beta features to enable. See [`SdkBeta`](#sdkbeta) for available options |
| `output_format` | `dict[str, Any] \| None` | `None` | Output format for structured responses (e.g., `{"type": "json_schema", "schema": {...}}`). See [Structured outputs](/docs/en/agent-sdk/structured-outputs) for details |
| `permission_prompt_tool_name` | `str \| None` | `None` | MCP tool name for permission prompts |
| `cwd` | `str \| Path \| None` | `None` | Current working directory |
| `cli_path` | `str \| Path \| None` | `None` | Custom path to the Claude Code CLI executable |
| `settings` | `str \| None` | `None` | Path to a settings file or an inline JSON string |
| `add_dirs` | `list[str \| Path]` | `[]` | Additional directories Claude can access. The SDK passes each entry to Claude Code as `--add-dir`, so with the `project` setting source Claude Code also [loads the directory's skills, commands, and subagents](/docs/en/permissions#additional-directories-grant-file-access-not-configuration) |
| `env` | `dict[str, str]` | `{}` | Environment variables merged on top of the inherited process environment. See [Environment variables](/docs/en/env-vars) for variables the underlying CLI reads, and [Handle slow or stalled API responses](#handle-slow-or-stalled-api-responses) for timeout-related variables. A settings file's [`env` block](/docs/en/settings-reference#env) can override your values; see the [`setting_sources`](#settingsource) option. Set `CLAUDE_AGENT_SDK_CLIENT_APP` to identify your app in the User-Agent header |
| `extra_args` | `dict[str, str \| None]` | `{}` | Additional CLI arguments to pass directly to the CLI |
| `max_buffer_size` | `int \| None` | `None` | Longest single message the SDK accepts from the CLI, in characters. `None` uses 1,048,576. A longer message raises [`CLIJSONDecodeError`](#clijsondecodeerror) |
| `debug_stderr` | `Any` | `sys.stderr` | *Deprecated* - The SDK ignores this value. Use the `stderr` callback for CLI stderr output |
| `stderr` | `Callable[[str], None] \| None` | `None` | Callback function for stderr output from CLI |
| `can_use_tool` | [`CanUseTool`](#canusetool) ` \| None` | `None` | Tool permission callback, invoked only when the [permission flow](/docs/en/agent-sdk/permissions#how-permissions-are-evaluated) falls through to a prompt. Not invoked for calls auto-approved by `allowed_tools`, allow rules, or `permission_mode`. An allow rule doesn't pre-approve the [actions no mode auto-approves](/docs/en/permission-modes#actions-no-mode-auto-approves). See [`CanUseTool`](#canusetool) for details |
| `ask_when_auto_mode_cannot_check` | `bool` | `False` | Set to `True` to get tool calls in your [`can_use_tool`](#canusetool) callback instead of denials when [auto mode's safety check](/docs/en/permission-modes#eliminate-prompts-with-auto-mode) isn't available. Claude Code denies some itself, such as when the check times out, and denies all if the session loads any custom [auto mode block rule](/docs/en/auto-mode-config#override-the-block-and-allow-rules). Use it only if a person answers, because allowed calls run unchecked. Requires Python Agent SDK 0.2.194 and Claude Code v2.1.339 or later |
| `hooks` | `dict[HookEvent, list[HookMatcher]] \| None` | `None` | Hook configurations for intercepting events |
| `user` | `str \| None` | `None` | On POSIX platforms, the OS user account the Claude Code subprocess runs as. Claude Code keeps the parent process's groups and environment, including `HOME`, and runs in `cwd` |
| `include_partial_messages` | `bool` | `False` | Include partial message streaming events. When enabled, [`StreamEvent`](#streamevent) messages are yielded |
| `include_hook_events` | `bool` | `False` | Include hook lifecycle events in the message stream as `HookEventMessage` objects |
| `forward_subagent_text` | `bool` | `False` | Forward subagent text and thinking blocks in the message stream. Without this option, Claude Code omits the text and thinking blocks of a subagent that runs in the [foreground](/docs/en/sub-agents#run-subagents-in-foreground-or-background). For nested subagents, skills with `context: fork`, and the Claude Code version each needs, see [Follow subagent messages](/docs/en/headless#follow-subagent-messages). Requires Python Agent SDK 0.2.140 or later |
| `verbatim_prompts` | `bool` | `False` | Deliver every prompt as written. The SDK sends each user message with `client_composed` set to `True`. See [`client_composed`](/docs/en/agent-sdk/typescript#sdkusermessage) for what Claude Code skips on those messages. Use this option when your prompt text includes content the end user didn't type. For per-turn control, leave it off and set `"client_composed": True` on individual streamed messages instead. While the option is on, the SDK overwrites any `client_composed` value you set. Requires Python Agent SDK 0.2.158 or later and Claude Code v2.1.248 or later; the CLI bundled with those SDK versions satisfies the Claude Code requirement |
| `fork_session` | `bool` | `False` | When resuming with `resume`, fork to a new session ID instead of continuing the original session |
| `resume_session_at` | `str \| None` | `None` | When resuming, load the conversation only up to and including the message with this UUID. Use with `resume`, and usually `fork_session`, to branch from an earlier point. Requires Python Agent SDK 0.2.137 or later |
| `resume_drops_turn` | `str \| None` | `None` | UUID of the user prompt whose turn a `resume_session_at` truncation discards. When set, the CLI refuses the resume if the discarded range holds entries not attributable to that turn. Requires Python Agent SDK 0.2.137 or later and Claude Code v2.1.223 or later; the CLI bundled with those SDK versions satisfies the Claude Code requirement |
| `agents` | `dict[str, AgentDefinition] \| None` | `None` | Programmatically defined subagents |
| `plugins` | `list[SdkPluginConfig]` | `[]` | Load custom plugins from local paths. See [Plugins](/docs/en/agent-sdk/plugins) for details |
| `sandbox` | [`SandboxSettings`](#sandboxsettings) ` \| None` | `None` | Configure sandbox behavior programmatically. See [Sandbox settings](#sandboxsettings) for details |
| `setting_sources` | `list[SettingSource] \| None` | `None` (CLI defaults: all sources) | Control which filesystem settings to load. Pass `[]` to disable user, project, and local settings. With `skills` set and this field unset, only user and project sources load. Set `setting_sources` explicitly to keep local settings. Endpoint-managed policy loads regardless; server-managed settings are fetched when the session authenticates with an organization credential on an [eligible configuration](/docs/en/server-managed-settings#platform-availability). For inputs read regardless of this option, see [What settingSources does not control](/docs/en/agent-sdk/claude-code-features#what-settingsources-does-not-control) |
| `skills` | `list[str] \| Literal["all"] \| None` | `None` | Limits the main agent's skills. Pass `"all"` to enable every discovered skill, or a list of skill names. Pass exact names only. The SDK rejects malformed and wildcard-form names with a `ValueError` before starting the Claude Code process; this check requires Python Agent SDK 0.2.129 or later. If you also pass `tools`, include `"Skill"` in that list. See [Skills](/docs/en/agent-sdk/skills) |
| `max_thinking_tokens` | `int \| None` | `None` | *Deprecated* - Maximum tokens for thinking blocks. Use `thinking` instead |
| `thinking` | [`ThinkingConfig`](#thinkingconfig) ` \| None` | `None` | Controls extended thinking behavior. Takes precedence over `max_thinking_tokens` |
| `effort` | [`EffortLevel`](#effortlevel) ` \| None` | `None` | Effort level for thinking depth. See [adjust the effort level](/docs/en/model-config#adjust-effort-level) |
| `session_store` | [`SessionStore`](/docs/en/agent-sdk/session-storage#the-sessionstore-interface) ` \| None` | `None` | Mirror session transcripts to an external backend so another host can resume them. See [Persist sessions to external storage](/docs/en/agent-sdk/session-storage) |
| `session_store_flush` | `Literal["batched", "eager"]` | `"batched"` | When to flush mirrored transcript entries to `session_store`. `"batched"` flushes once per turn or when the buffer fills; `"eager"` triggers a background flush after every frame. Ignored when `session_store` is `None` |
| `load_timeout_ms` | `int` | `60000` | Per-call timeout for `session_store.load()` and `list_subkeys()` during resume materialization, in milliseconds |
| `task_budget` | `TaskBudget \| None` | `None` | API-side token budget. Sent as `output_config.task_budget` with the `task-budgets-2026-03-13` beta header. Pass `{"total": <int>}`. |
| `client_app` | `str \| None` | `None` | Your app's identifier in the User-Agent header, such as `"my-app/1.0.0"`. Requires Python Agent SDK 0.2.181 or later |

#### Handle slow or stalled API responses

The CLI subprocess reads several environment variables that control API timeouts and stall detection. Pass them through `ClaudeAgentOptions.env`:

```python theme={null}
from claude_agent_sdk import ClaudeAgentOptions

options = ClaudeAgentOptions(
    env={
        "API_TIMEOUT_MS": "120000",
        "CLAUDE_CODE_MAX_RETRIES": "2",
        "CLAUDE_ASYNC_AGENT_STALL_TIMEOUT_MS": "120000",
    },
)
```

* [`API_TIMEOUT_MS`](/docs/en/env-vars): how long each request attempt can wait for response headers, in milliseconds. It doesn't limit how long a streaming response runs after the headers arrive. Default `600000`. Applies to the main loop and all subagents.
* `CLAUDE_CODE_MAX_RETRIES`: maximum API retries. Default `10`, capped at `15`. Each retry gets its own `API_TIMEOUT_MS` window.

  For unattended runs that need to wait through longer outages, set [`CLAUDE_CODE_RETRY_WATCHDOG=1`](/docs/en/errors#tune-retry-behavior) to keep retrying transient capacity errors. With `CLAUDE_CODE_RETRY_WATCHDOG` set on v2.1.199 or later, the cap doesn't apply, and the default for other transient errors is `300`.
* `CLAUDE_ASYNC_AGENT_STALL_TIMEOUT_MS`: stall watchdog for subagents. While the stream watchdog is on, the default is `CLAUDE_STREAM_IDLE_TIMEOUT_MS` plus 5 minutes, which comes to `600000` unless you raise that variable. With the stream watchdog off, the default is `600000`. Before v2.1.257, the default was always `600000`.

  The timer resets on each stream event. On a stall, Claude Code aborts the subagent and reports the stall to the parent. For a background subagent, it also marks the task failed and attaches any partial result.
* `CLAUDE_ENABLE_STREAM_WATCHDOG` with `CLAUDE_STREAM_IDLE_TIMEOUT_MS`: stream watchdog that aborts the request when headers have arrived but the response body stops streaming. The watchdog is on by default for all providers; set `CLAUDE_ENABLE_STREAM_WATCHDOG=0` to disable it. `CLAUDE_STREAM_IDLE_TIMEOUT_MS` defaults to `300000` and is clamped to that minimum. After the abort, [Automatic retries](/docs/en/errors#automatic-retries) covers what Claude Code does, based on how far the response had progressed.

  While the watchdog waits out a response that a gateway behind `ANTHROPIC_BASE_URL` holds open with keep-alive pings, a host that sets `include_partial_messages` keeps receiving `ping` [`StreamEvent`](#streamevent) messages. Read those frames as liveness rather than timing the session out on silence. Before v2.1.257, the frames stopped 5 minutes after the last real stream event.

### `OutputFormat`

Configuration for structured output validation. Pass this as a `dict` to the `output_format` field on `ClaudeAgentOptions`:

```python theme={null}
# Expected dict shape for output_format
{
    "type": "json_schema",
    "schema": {...},  # Your JSON Schema definition
}
```

| Field | Required | Description |
| :- | :- | :- |
| `type` | Yes | Must be `"json_schema"` for JSON Schema validation |
| `schema` | Yes | JSON Schema definition for output validation |

### `SystemPromptPreset`

Configuration for using Claude Code's preset system prompt with optional additions.

```python theme={null}
class SystemPromptPreset(TypedDict):
    type: Literal["preset"]
    preset: Literal["claude_code"]
    append: NotRequired[str]
    exclude_dynamic_sections: NotRequired[bool]
    snapshot: NotRequired[bool]
```

| Field | Required | Description |
| :- | :- | :- |
| `type` | Yes | Must be `"preset"` to use a preset system prompt |
| `preset` | Yes | Must be `"claude_code"` to use Claude Code's system prompt |
| `append` | No | Additional instructions to append to the preset system prompt |
| `exclude_dynamic_sections` | No | Move per-user context, such as the auto memory location, from the system prompt into the first user message. Improves prompt-cache reuse across users and machines. See [Modify system prompts](/docs/en/agent-sdk/modifying-system-prompts#improve-prompt-caching-across-users-and-machines) |
| `snapshot` | No | Set to `False` to rebuild the system prompt on every request instead of [reusing the prompt the session recorded on its first request](/docs/en/agent-sdk/modifying-system-prompts#change-the-prompt-of-an-existing-session). Requires `claude-agent-sdk` v0.2.153 or later |

### `SystemPromptCustom`

A custom system prompt in object form, equivalent to passing a string as `system_prompt`, that can also set `snapshot`. Requires `claude-agent-sdk` v0.2.153 or later.

```python theme={null}
class SystemPromptCustom(TypedDict):
    type: Literal["custom"]
    prompt: str
    snapshot: NotRequired[bool]
```

| Field | Required | Description |
| :- | :- | :- |
| `type` | Yes | Must be `"custom"` |
| `prompt` | Yes | The system prompt text. Passed to the CLI as a command-line argument, so the [command-line length limits](#systempromptfile) apply |
| `snapshot` | No | Same as [`SystemPromptPreset.snapshot`](#systempromptpreset), applied to `prompt` |

### `SystemPromptFile`

Configuration for loading a custom system prompt from a file instead of passing it as a string. The SDK maps this to the CLI [`--system-prompt-file`](/docs/en/cli-reference#system-prompt-flags) flag. Use the file form when the prompt is large: the SDK passes a string `system_prompt` on the CLI subprocess argv, which is subject to OS command-line length limits before the SDK sends any API request. On Linux a single argument longer than roughly 128 KB fails at process spawn with `Argument list too long`. On Windows the whole command line is capped at roughly 32 KB, so the string form fails at a lower threshold.

```python theme={null}
class SystemPromptFile(TypedDict):
    type: Literal["file"]
    path: str
```

| Field | Required | Description |
| :- | :- | :- |
| `type` | Yes | Must be `"file"` to load the prompt from disk |
| `path` | Yes | Path to a file containing the system prompt |

### `SettingSource`

Controls which filesystem-based configuration sources the SDK loads settings from.

```python theme={null}
SettingSource = Literal["user", "project", "local"]
```

| Value | Description | Location |
| :- | :- | :- |
| `"user"` | Global user settings | `~/.claude/settings.json` |
| `"project"` | Shared project settings (version controlled) | `.claude/settings.json` |
| `"local"` | Local project settings, gitignored when Claude Code saves a setting to it | `.claude/settings.local.json` |

#### Default behavior

When you leave `setting_sources` unset, `query()` loads user, project, and local settings, the same as the Claude Code CLI. If you set the `skills` option, the default differs, as the [`setting_sources`](#claudeagentoptions) row describes.

For managed policy and other inputs that load independently of `setting_sources`, see [What settingSources does not control](/docs/en/agent-sdk/claude-code-features#what-settingsources-does-not-control).

#### Why use setting_sources

**Disable filesystem settings:**

```python theme={null}
# Do not load user, project, or local settings from disk
import asyncio
from claude_agent_sdk import query, ClaudeAgentOptions


async def main():
    async for message in query(
        prompt="Analyze this code",
        options=ClaudeAgentOptions(
            setting_sources=[]
        ),
    ):
        print(message)


asyncio.run(main())
```

> [!NOTE]
>
> In Python SDK 0.1.59 and earlier, an empty list was treated the same as omitting the option, so `setting_sources=[]` did not disable filesystem settings. Upgrade to a newer release if you need an empty list to take effect. The TypeScript SDK is not affected.

**Load only specific setting sources:**

```python theme={null}
# Load only project settings, ignore user and local
import asyncio
from claude_agent_sdk import query, ClaudeAgentOptions


async def main():
    async for message in query(
        prompt="Run CI checks",
        options=ClaudeAgentOptions(
            setting_sources=["project"]  # Only .claude/settings.json
        ),
    ):
        print(message)


asyncio.run(main())
```

**SDK-only applications:**

```python theme={null}
# Define everything programmatically.
# Pass [] to opt out of filesystem setting sources.
import asyncio
from claude_agent_sdk import AgentDefinition, ClaudeAgentOptions, query


async def main():
    async for message in query(
        prompt="Review this PR",
        options=ClaudeAgentOptions(
            setting_sources=[],
            agents={
                "code-reviewer": AgentDefinition(
                    description="Reviews code changes",
                    prompt="You are a code reviewer. Report issues in the diff.",
                ),
            },
            allowed_tools=["Read", "Grep", "Glob"],
        ),
    ):
        print(message)


asyncio.run(main())
```

To load CLAUDE.md project instructions, include `"project"` in `setting_sources`. See [Modify system prompts](/docs/en/agent-sdk/modifying-system-prompts#claude-md-files-for-project-level-instructions) for how CLAUDE.md loading interacts with the system prompt options.

#### Settings precedence

When the SDK loads more than one settings file, most settings follow this [precedence](/docs/en/settings#settings-precedence) (highest to lowest):

1. Local settings (`.claude/settings.local.json`)
2. Project settings (`.claude/settings.json`)
3. User settings (`~/.claude/settings.json`)

Permission rules you pass in `allowed_tools` or `settings` [add to](/docs/en/settings#lists-merge-instead-of-overriding) these files' rules. For most single values, Claude Code takes the one in `settings` over these files. Managed policy settings take precedence over most programmatic options.

### `AgentDefinition`

Configuration for a subagent defined programmatically.

```python theme={null}
@dataclass
class AgentDefinition:
    description: str
    prompt: str
    tools: list[str] | None = None
    disallowedTools: list[str] | None = None
    model: str | None = None
    skills: list[str] | None = None
    memory: Literal["user", "project", "local"] | None = None
    mcpServers: list[str | dict[str, Any]] | None = None
    initialPrompt: str | None = None
    maxTurns: int | None = None
    background: bool | None = None
    effort: EffortLevel | int | None = None
    permissionMode: PermissionMode | None = None
```

| Field | Required | Description |
| :- | :- | :- |
| `description` | Yes | Natural language description of when to use this agent |
| `prompt` | Yes | The agent's system prompt |
| `tools` | No | Array of tool names available to this agent. If omitted, inherits every [tool available to subagents](/docs/en/sub-agents#available-tools) |
| `disallowedTools` | No | Array of tool names to remove from the agent's tool set. MCP server-level patterns are also accepted: `mcp__server` or `mcp__server__*` removes every tool from that server, and `mcp__*` removes every MCP tool from any server |
| `model` | No | Model override for this agent. Accepts an alias such as `"sonnet"`, `"opus"`, `"haiku"`, or `"inherit"`, or a full model ID. When you omit it, Claude Code picks the model in the [subagent model order](/docs/en/sub-agents#choose-a-model) |
| `skills` | No | List of skill names to preload into the agent's context at startup. Unlisted skills remain invocable through the Skill tool |
| `memory` | No | Memory source for this agent: `"user"`, `"project"`, or `"local"` |
| `mcpServers` | No | MCP servers to add to any that this agent inherits. Each entry is a server name or an inline `{name: config}` dict |
| `initialPrompt` | No | Auto-submitted as the first user turn when this agent runs as the main thread agent |
| `maxTurns` | No | Maximum number of agentic turns before the agent stops |
| `background` | No | Run this agent as a non-blocking background task when invoked |
| `effort` | No | Reasoning effort level for this agent. Accepts a named level or an integer. See [`EffortLevel`](#effortlevel) |
| `permissionMode` | No | Permission mode for tool execution within this agent. The [subagent inheritance rules](/docs/en/agent-sdk/permissions#available-modes) decide when it applies. See [`PermissionMode`](#permissionmode) |

> [!NOTE]
>
> `AgentDefinition` field names use camelCase, such as `disallowedTools`, `permissionMode`, and `maxTurns`. These names map directly to the wire format shared with the TypeScript SDK. This differs from `ClaudeAgentOptions`, which uses Python snake_case for the equivalent top-level fields such as `disallowed_tools` and `permission_mode`. Because `AgentDefinition` is a dataclass, passing a snake_case keyword raises a `TypeError` at construction time.

### `PermissionMode`

Permission modes for controlling tool execution. For the controls that still apply in `bypassPermissions` mode, see [Bypass permissions mode](/docs/en/agent-sdk/permissions#bypass-permissions-mode-bypasspermissions).

```python theme={null}
PermissionMode = Literal[
    "default",  # Standard permission behavior
    "acceptEdits",  # Auto-accept file edits
    "plan",  # Planning mode - Claude explores and plans
    "dontAsk",  # Deny calls that would otherwise prompt
    "bypassPermissions",  # Bypass most permission checks (use with caution)
    "auto",  # A model classifier reviews actions such as shell commands and network requests
]
```

### `EffortLevel`

Effort levels for guiding thinking depth.

```python theme={null}
EffortLevel = Literal[
    "low",  # Minimal thinking, fastest responses
    "medium",  # Moderate thinking
    "high",  # Deep reasoning
    "xhigh",  # Extended reasoning; falls back to "high" on models that don't support it
    "max",  # Maximum effort
]
```

### `CanUseTool`

Type alias for tool permission callback functions.

```python theme={null}
CanUseTool = Callable[
    [str, dict[str, Any], ToolPermissionContext], Awaitable[PermissionResult]
]
```

The callback receives:

* `tool_name`: Name of the tool being called
* `input_data`: The tool's input parameters
* `context`: A `ToolPermissionContext` with additional information

Returns a `PermissionResult` (either `PermissionResultAllow` or `PermissionResultDeny`).

The callback replaces the interactive permission prompt. The SDK calls `can_use_tool` when the [permission evaluation flow](/docs/en/agent-sdk/permissions#how-permissions-are-evaluated) resolves to a prompt. Calls approved in either of these ways run without calling `can_use_tool`:

* A call that an `allowed_tools` entry or a settings allow rule approves
* A call the permission mode approves, such as a file edit in `acceptEdits` mode

To check those calls, use a [`PreToolUse` hook](/docs/en/agent-sdk/hooks), which runs for them too.

An allow rule doesn't pre-approve the [actions no mode auto-approves](/docs/en/permission-modes#actions-no-mode-auto-approves); see [How permissions are evaluated](/docs/en/agent-sdk/permissions#how-permissions-are-evaluated) for which of them reach the callback and what happens in `dontAsk` and `auto` mode.

### `ToolPermissionContext`

Context information passed to tool permission callbacks.

```python theme={null}
@dataclass
class ToolPermissionContext:
    signal: Any | None = None  # Future: abort signal support
    suggestions: list[PermissionUpdate] = field(default_factory=list)
    tool_use_id: str | None = None
    agent_id: str | None = None
    blocked_path: str | None = None
    decision_reason: str | None = None
    title: str | None = None
    display_name: str | None = None
    description: str | None = None
    auto_mode_unchecked: bool = False
```

| Field | Type | Description |
| :- | :- | :- |
| `signal` | `Any \| None` | Reserved for future abort signal support |
| `suggestions` | `list[PermissionUpdate]` | Permission update suggestions from the CLI. Bash prompts can include a suggestion with the `localSettings` destination, so returning it in `updated_permissions` writes the rule to `.claude/settings.local.json` and persists across sessions. |
| `tool_use_id` | `str \| None` | Identifier of the specific tool call this prompt is for. Always populated when delivered to `can_use_tool` |
| `agent_id` | `str \| None` | Sub-agent ID when the call originates from a subagent; `None` for the main agent |
| `blocked_path` | `str \| None` | File path that triggered the permission request, when applicable. For example, when a Bash command tries to access a path outside allowed directories |
| `decision_reason` | `str \| None` | Reason this permission request was triggered. Forwarded from a PreToolUse hook's `permissionDecisionReason` when the hook returned `"ask"` |
| `title` | `str \| None` | Full permission prompt sentence, such as `Claude wants to read foo.txt`. Use as the primary prompt text when present |
| `display_name` | `str \| None` | Short noun phrase for the tool action, such as `Read file`, suitable for button labels |
| `description` | `str \| None` | Human-readable subtitle for the permission UI |
| `auto_mode_unchecked` | `bool` | `True` when Claude Code asks your app in place of [auto mode's safety check](/docs/en/permission-modes#eliminate-prompts-with-auto-mode). Show a person the `decision_reason` text, and say that auto mode didn't check the call. A [`PermissionResultAllow`](#permissionresultallow) result covers only that call: Claude Code drops any `updated_permissions` you return. See [`ask_when_auto_mode_cannot_check`](#claudeagentoptions). Requires Python Agent SDK 0.2.194 or later |

### `PermissionResult`

Union type for permission callback results.

```python theme={null}
PermissionResult = PermissionResultAllow | PermissionResultDeny
```

### `PermissionResultAllow`

Result indicating the tool call should be allowed.

```python theme={null}
@dataclass
class PermissionResultAllow:
    behavior: Literal["allow"] = "allow"
    updated_input: dict[str, Any] | None = None
    updated_permissions: list[PermissionUpdate] | None = None
```

| Field | Type | Default | Description |
| :- | :- | :- | :- |
| `behavior` | `Literal["allow"]` | `"allow"` | Must be "allow" |
| `updated_input` | `dict[str, Any] \| None` | `None` | Modified input to use instead of original |
| `updated_permissions` | `list[PermissionUpdate] \| None` | `None` | Permission updates to apply |

If you return `PermissionResultAllow` with more than 4,096 items in `updated_permissions`, Claude Code treats the result as invalid and denies the tool call. Each [`PermissionUpdate`](#permissionupdate) counts as one item, and so does each entry in its `rules` or `directories` list. The denial message ends with `updatedPermissions may hold at most 4096 updates, rules and directories in all.` To avoid the denial, return 4,096 items or fewer.

### `PermissionResultDeny`

Result indicating the tool call should be denied.

```python theme={null}
@dataclass
class PermissionResultDeny:
    behavior: Literal["deny"] = "deny"
    message: str = ""
    interrupt: bool = False
```

| Field | Type | Default | Description |
| :- | :- | :- | :- |
| `behavior` | `Literal["deny"]` | `"deny"` | Must be "deny" |
| `message` | `str` | `""` | Message explaining why the tool was denied |
| `interrupt` | `bool` | `False` | Whether to interrupt the current execution |

### `PermissionUpdate`

Configuration for updating permissions programmatically.

```python theme={null}
@dataclass
class PermissionUpdate:
    type: Literal[
        "addRules",
        "replaceRules",
        "removeRules",
        "setMode",
        "addDirectories",
        "removeDirectories",
    ]
    rules: list[PermissionRuleValue] | None = None
    behavior: Literal["allow", "deny", "ask"] | None = None
    mode: PermissionMode | None = None
    directories: list[str] | None = None
    destination: (
        Literal["userSettings", "projectSettings", "localSettings", "session"] | None
    ) = None
```

| Field | Type | Description |
| :- | :- | :- |
| `type` | `Literal[...]` | The type of permission update operation |
| `rules` | `list[PermissionRuleValue] \| None` | Rules for add/replace/remove operations |
| `behavior` | `Literal["allow", "deny", "ask"] \| None` | Behavior for rule-based operations |
| `mode` | `PermissionMode \| None` | Mode for setMode operation |
| `directories` | `list[str] \| None` | Directories for add/remove directory operations |
| `destination` | `Literal[...] \| None` | Where to apply the permission update |

### `PermissionRuleValue`

A rule to add, replace, or remove in a permission update.

```python theme={null}
@dataclass
class PermissionRuleValue:
    tool_name: str
    rule_content: str | None = None
```

### `ToolsPreset`

Preset tools configuration for using Claude Code's default tool set.

```python theme={null}
class ToolsPreset(TypedDict):
    type: Literal["preset"]
    preset: Literal["claude_code"]
```

### `ThinkingConfig`

Controls extended thinking behavior. A union of three configurations:

```python theme={null}
ThinkingDisplay = Literal["summarized", "omitted"]


class ThinkingConfigAdaptive(TypedDict):
    type: Literal["adaptive"]
    display: NotRequired[ThinkingDisplay]


class ThinkingConfigEnabled(TypedDict):
    type: Literal["enabled"]
    budget_tokens: int
    display: NotRequired[ThinkingDisplay]


class ThinkingConfigDisabled(TypedDict):
    type: Literal["disabled"]


ThinkingConfig = ThinkingConfigAdaptive | ThinkingConfigEnabled | ThinkingConfigDisabled
```

| Variant | Fields | Description |
| :- | :- | :- |
| `adaptive` | `type`, `display` | Claude adaptively decides when to think |
| `enabled` | `type`, `budget_tokens`, `display` | Enable thinking with a specific token budget |
| `disabled` | `type` | Turn thinking off [where the model and provider allow it](/docs/en/model-config#where-you-cant-turn-thinking-off) |

The optional `display` field controls whether thinking text is returned `"summarized"` or `"omitted"`. On Claude Opus 4.7 and later, the API default is `"omitted"`, so set `"summarized"` to receive thinking content in [`ThinkingBlock`](#thinkingblock) outputs. On providers such as Amazon Bedrock and Google Cloud's Agent Platform, Claude Code doesn't pass `display` for earlier models it recognizes. Those are Opus 4.6, Sonnet 4.6, Haiku 4.5, and earlier models, which use their default.

Because these are `TypedDict` classes, they're plain dicts at runtime. Either construct them as dict literals or call the class like a constructor; both produce a `dict`. Access fields with `config["budget_tokens"]`, not `config.budget_tokens`:

```python theme={null}
from claude_agent_sdk import ClaudeAgentOptions, ThinkingConfigEnabled

# Option 1: dict literal (recommended, no import needed)
options = ClaudeAgentOptions(thinking={"type": "enabled", "budget_tokens": 20000})

# Option 2: constructor-style (returns a plain dict)
config = ThinkingConfigEnabled(type="enabled", budget_tokens=20000)
print(config["budget_tokens"])  # 20000
# config.budget_tokens would raise AttributeError
```

### `TaskBudget`

API-side task budget in tokens, used with the `task_budget` field in `ClaudeAgentOptions`.

```python theme={null}
class TaskBudget(TypedDict):
    total: int
```

| Field | Type | Description |
| :- | :- | :- |
| `total` | `int` | Total token budget for the task |

Because this is a `TypedDict`, pass it as a plain dict, such as `ClaudeAgentOptions(task_budget={"total": 50000})`.

### `SdkBeta`

Literal type for SDK beta features.

```python theme={null}
SdkBeta = Literal["context-1m-2025-08-07"]
```

Use with the `betas` field in `ClaudeAgentOptions` to enable beta features.

To run a session with a [1M-token context window](/docs/en/model-config#extended-context), set the `model` field to one of the following:

* A model that has that window by default, such as `claude-opus-5-5`. Its sessions [compact near 400K tokens](/docs/en/model-config#compaction-near-400k-on-a-1m-model) by default
* The `[1m]` variant of a model that has one, such as `claude-opus-4-6[1m]`

### `McpSdkServerConfig`

Configuration for an in-process MCP server. Create one with `create_sdk_mcp_server()`. To use your own `mcp.server.Server` object, set all three fields in the dict and put that object in the `instance` field.

```python theme={null}
class McpSdkServerConfig(TypedDict):
    type: Literal["sdk"]
    name: str
    instance: Any  # MCP Server instance
```

### `McpServerConfig`

Union type for MCP server configurations.

```python theme={null}
McpServerConfig = (
    McpStdioServerConfig | McpSSEServerConfig | McpHttpServerConfig | McpSdkServerConfig
)
```

#### `McpStdioServerConfig`

```python theme={null}
class McpStdioServerConfig(TypedDict):
    type: NotRequired[Literal["stdio"]]  # Optional for backwards compatibility
    command: str
    args: NotRequired[list[str]]
    env: NotRequired[dict[str, str]]
```

#### `McpSSEServerConfig`

```python theme={null}
class McpSSEServerConfig(TypedDict):
    type: Literal["sse"]
    url: str
    headers: NotRequired[dict[str, str]]
```

#### `McpHttpServerConfig`

```python theme={null}
class McpHttpServerConfig(TypedDict):
    type: Literal["http"]
    url: str
    headers: NotRequired[dict[str, str]]
```

### `McpServerStatusConfig`

The configuration of an MCP server as reported by [`get_mcp_status()`](#methods). This is the union of all [`McpServerConfig`](#mcpserverconfig) transport variants plus an output-only `claudeai-proxy` variant for servers proxied through claude.ai.

```python theme={null}
McpServerStatusConfig = (
    McpStdioServerConfig
    | McpSSEServerConfig
    | McpHttpServerConfig
    | McpSdkServerConfigStatus
    | McpClaudeAIProxyServerConfig
)
```

`McpSdkServerConfigStatus` is the serializable form of [`McpSdkServerConfig`](#mcpsdkserverconfig) with only `type` (`"sdk"`) and `name` (`str`) fields; the in-process `instance` is omitted. `McpClaudeAIProxyServerConfig` has `type` (`"claudeai-proxy"`), `url` (`str`), and `id` (`str`) fields.

### `McpStatusResponse`

Response from [`ClaudeSDKClient.get_mcp_status()`](#methods). Wraps the list of server statuses under the `mcpServers` key.

```python theme={null}
class McpStatusResponse(TypedDict):
    mcpServers: list[McpServerStatus]
```

### `McpServerStatus`

Status of a connected MCP server, contained in [`McpStatusResponse`](#mcpstatusresponse).

```python theme={null}
class McpServerStatus(TypedDict):
    name: str
    status: McpServerConnectionStatus  # "connected" | "failed" | "needs-auth" | "pending" | "disabled"
    serverInfo: NotRequired[McpServerInfo]
    error: NotRequired[str]
    config: NotRequired[McpServerStatusConfig]
    scope: NotRequired[str]
    tools: NotRequired[list[McpToolInfo]]
```

| Field | Type | Description |
| :- | :- | :- |
| `name` | `str` | Server name |
| `status` | `str` | One of `"connected"`, `"failed"`, `"needs-auth"`, `"pending"`, or `"disabled"` |
| `serverInfo` | `dict` (optional) | Server name and version (`{"name": str, "version": str}`) |
| `error` | `str` (optional) | Error message if the server failed to connect |
| `config` | [`McpServerStatusConfig`](#mcpserverstatusconfig) (optional) | Server configuration. Same shape as [`McpServerConfig`](#mcpserverconfig) (stdio, SSE, HTTP, or SDK), plus a `claudeai-proxy` variant for servers connected through claude.ai |
| `scope` | `str` (optional) | Configuration scope |
| `tools` | `list` (optional) | Tools provided by this server, each with `name` and `annotations` fields |

### `ContextUsageResponse`

Response from [`ClaudeSDKClient.get_context_usage()`](#methods). The response includes the payload Claude Code renders for the `/context` command in an interactive session. Alongside the token counts, that payload carries display fields such as `color` and `gridRows` that Claude Code uses to draw the `/context` usage grid.

Claude Code builds this payload by sending several requests to the [token-counting](https://platform.claude.com/docs/en/build-with-claude/token-counting) API. These requests don't appear in the message stream, so cost tracking that reads the stream won't see them. On the Anthropic API, token counting isn't billed.

```python theme={null}
class ContextUsageResponse(TypedDict):
    categories: list[ContextUsageCategory]
    totalTokens: int
    maxTokens: int
    rawMaxTokens: int
    percentage: float
    model: str
    isAutoCompactEnabled: bool
    memoryFiles: list[dict[str, Any]]
    mcpTools: list[dict[str, Any]]
    agents: list[dict[str, Any]]
    gridRows: list[list[dict[str, Any]]]
    autoCompactThreshold: NotRequired[int]
    deferredBuiltinTools: NotRequired[list[dict[str, Any]]]
    systemTools: NotRequired[list[dict[str, Any]]]
    systemPromptSections: NotRequired[list[dict[str, Any]]]
    slashCommands: NotRequired[dict[str, Any]]
    skills: NotRequired[dict[str, Any]]  # skill usage with frontmatter breakdown
    messageBreakdown: NotRequired[dict[str, Any]]  # message tokens by type
    apiUsage: NotRequired[dict[str, Any] | None]
```

Each `ContextUsageCategory` entry carries `name`, `tokens`, `color`, and an optional `isDeferred` flag. `totalTokens` is the session's current context usage, and `maxTokens` is the window that usage is measured against. That window is the model's context window, or the lower auto-compaction window when one applies, and `rawMaxTokens` carries the same value as `maxTokens`.

`apiUsage` holds the usage from the latest API response, not a running total for the session. The optional `deferredBuiltinTools`, `systemTools`, and `systemPromptSections` keys are absent from the response.

### `SdkPluginConfig`

Configuration for loading plugins in the SDK.

```python theme={null}
class SdkPluginConfig(TypedDict):
    type: Literal["local"]
    path: str
```

| Field | Type | Description |
| :- | :- | :- |
| `type` | `Literal["local"]` | Must be `"local"` (only local plugins currently supported) |
| `path` | `str` | Absolute or relative path to the plugin directory |

**Example:**

```python theme={null}
plugins = [
    {"type": "local", "path": "./my-plugin"},
    {"type": "local", "path": "/absolute/path/to/plugin"},
]
```

For complete information on creating and using plugins, see [Plugins](/docs/en/agent-sdk/plugins).

## Message Types

### `Message`

Union type of all possible messages.

```python theme={null}
Message = (
    UserMessage
    | AssistantMessage
    | SystemMessage
    | ResultMessage
    | StreamEvent
    | RateLimitEvent
    | ConversationResetMessage
)
```

### `UserMessage`

User input message.

```python theme={null}
@dataclass
class UserMessage:
    content: str | list[ContentBlock]
    uuid: str | None = None
    parent_tool_use_id: str | None = None
    tool_use_result: dict[str, Any] | None = None
    origin: MessageOrigin | None = None
```

| Field | Type | Description |
| :- | :- | :- |
| `content` | `str \| list[ContentBlock]` | Message content as text or content blocks |
| `uuid` | `str \| None` | Unique message identifier |
| `parent_tool_use_id` | `str \| None` | Tool use ID if this message is a tool result response |
| `tool_use_result` | `dict[str, Any] \| None` | Tool result data if applicable |
| `origin` | `MessageOrigin \| None` | Provenance of this message, populated on injected turns such as task notifications and peer messages. `None` when the CLI didn't attribute it. Requires Python Agent SDK 0.2.137 or later |

The SDK passes `tool_use_result` through from the CLI unmodified. For a tool on an external MCP server whose result contains `resource_link` blocks, the dict has a `resourceLinks` key holding a list of dicts with the keys of the TypeScript [`SDKMcpResourceLink`](/docs/en/agent-sdk/typescript#sdkmcpresourcelink) type. Claude receives each link as a line of text in the tool result. To render the files the server returned, read `resourceLinks` instead of parsing that text. The `resourceLinks` key requires Python Agent SDK 0.2.150 or later and Claude Code v2.1.257 or later; the CLI bundled with that SDK version satisfies the Claude Code requirement.

The CLI omits the key when the result has no links and on results from subagents. The CLI keeps at most 50 links per result and stops adding links once the list reaches 64 KiB of serialized JSON. A tool you define in-process with [`tool()`](#tool) never produces the key, because the SDK flattens its `resource_link` blocks to text before the CLI sees the result.

### `AssistantMessage`

Assistant response message with content blocks.

```python theme={null}
@dataclass
class AssistantMessage:
    content: list[ContentBlock]
    model: str
    parent_tool_use_id: str | None = None
    error: AssistantMessageError | None = None
    usage: dict[str, Any] | None = None
    message_id: str | None = None
    stop_reason: str | None = None
    session_id: str | None = None
    uuid: str | None = None
```

| Field | Type | Description |
| :- | :- | :- |
| `content` | `list[ContentBlock]` | List of content blocks in the response |
| `model` | `str` | Model that generated the response |
| `parent_tool_use_id` | `str \| None` | For a subagent Claude started, the ID of the tool call that first started it. `None` for main-session messages. See [Follow subagent messages](/docs/en/headless#follow-subagent-messages) |
| `error` | [`AssistantMessageError`](#assistantmessageerror) ` \| None` | Error type if the response encountered an error |
| `usage` | `dict[str, Any] \| None` | Per-step token usage, with the same keys as [`ResultMessage.usage`](#resultmessage). Before you use the counts, see [Track per-step usage](/docs/en/agent-sdk/cost-tracking#track-per-step-usage) |
| `message_id` | `str \| None` | API message ID. Multiple messages from one turn share the same ID |
| `stop_reason` | `str \| None` | Usually `None`. Read the turn's stop reason from [`ResultMessage`](#resultmessage) |
| `session_id` | `str \| None` | ID of the session this message belongs to |
| `uuid` | `str \| None` | Unique message identifier within the session transcript |

### `AssistantMessageError`

Possible error types for assistant messages.

```python theme={null}
AssistantMessageError = Literal[
    "authentication_failed",
    "billing_error",
    "rate_limit",
    "invalid_request",
    "server_error",
    "unknown",
]
```

The underlying CLI process can emit error types this Literal doesn't list, such as `max_output_tokens`. The SDK passes the value through unmodified, so treat strings outside this list the way you treat `unknown`. The TypeScript [`SDKAssistantMessageError`](/docs/en/agent-sdk/typescript#sdkassistantmessage) type lists the full set of values the CLI can emit.

### `SystemMessage`

System message with metadata.

```python theme={null}
@dataclass
class SystemMessage:
    subtype: str
    data: dict[str, Any]
```

Subtypes that have no dataclass of their own arrive as `SystemMessage`. To follow the session between turns, set [`CLAUDE_CODE_EMIT_SESSION_STATE_EVENTS=1`](/docs/en/env-vars#variables) and read `message.data["state"]` on each message whose `subtype` is `session_state_changed`. [`SDKSessionStateChangedMessage`](/docs/en/agent-sdk/typescript#sdksessionstatechangedmessage) lists the states it can carry. Iterate with `receive_messages()` to read them: `receive_response()` stops at the `ResultMessage`, and a `session_state_changed` message can follow that result.

### `ResultMessage`

Final result message with cost and usage information.

```python theme={null}
@dataclass
class ResultMessage:
    subtype: str
    duration_ms: int
    duration_api_ms: int
    is_error: bool
    num_turns: int
    session_id: str
    stop_reason: str | None = None
    total_cost_usd: float | None = None
    usage: dict[str, Any] | None = None
    result: str | None = None
    structured_output: Any = None
    model_usage: dict[str, ModelUsage] | None = None
    permission_denials: list[Any] | None = None
    deferred_tool_use: DeferredToolUse | None = None
    errors: list[str] | None = None
    api_error_status: int | None = None
    uuid: str | None = None
    terminal_reason: str | None = None
    origin: MessageOrigin | None = None
```

The `subtype` field determines which other fields are populated. It is one of `"success"`, `"error_during_execution"`, `"error_max_turns"`, `"error_max_budget_usd"`, or `"error_max_structured_output_retries"`. The Python dataclass flattens all variants into one shape, so fields that don't apply to the returned subtype are `None`.

Several fields carry diagnostic detail about how the conversation ended:

* `is_error`: `True` when the conversation ended in an error state. Always `True` on the `error_*` subtypes. On `subtype="success"` it is `True` in three cases. Check `stop_reason` to tell them apart:
  * `"refusal"`: the model declined to respond. Read the refusal text in `result`, or in the preceding `AssistantMessage` when `result` is empty.
  * `"tool_deferred_unavailable"`: the [deferred tool](/docs/en/hooks#defer-a-tool-call-for-later) was no longer available when you resumed the session, for example because its MCP server wasn't connected. In the two cases below, a prompt you send after resuming counts the same as one passed with the resume:
    * No prompt: by default, the call is still pending. Make the tool available and resume again without a prompt, and the call runs first.
    * A prompt: by default, the prompt doesn't reach Claude and the call is still pending. To continue without the tool, [drop the call](/docs/en/hooks#resume-when-a-deferred-tool-is-unavailable).
  * Any other value: the turn ended on an error that Claude Code reported in place of a model response, such as an API error. Read `terminal_reason` for the cause, `result` for the message, and `api_error_status` for the HTTP status when the API returned one.
* `api_error_status`: the HTTP status code of the terminating API error. `None` when the turn ended without one. Populated only on `subtype="success"`.
* `result`: text of the final assistant message on `subtype="success"`, or `None` on the `error_*` subtypes. When `subtype="success"` and `is_error=True`, this holds the API error string if one is available but can be empty, so check `api_error_status` and the preceding `AssistantMessage` content for detail.
* `errors`: loop-level error strings such as the max-turns message. Populated only on the `error_*` subtypes.
* `terminal_reason`: why the query loop ended, such as `"completed"`, `"max_turns"`, `"api_error"`, `"aborted_streaming"`, or `"aborted_tools"`. A value of `"aborted_streaming"` or `"aborted_tools"` means the turn was aborted before completing. Common causes are [`interrupt()`](#claudesdkclient) and a permission callback returning [`PermissionResultDeny`](#permissionresultdeny) with `interrupt=True`. `None` on CLI versions that predate the field, on results from local commands such as `/voice` or `/usage`, which bypass the query loop, or on synthesized error results emitted when the session fails fatally. Mirrors the TypeScript SDK's [`SDKResultMessage.terminal_reason`](/docs/en/agent-sdk/typescript#sdkresultmessage), which lists the full set of values.
* `origin`: origin of the user message that triggered this turn. Requires Python Agent SDK 0.2.137 or later. Don't suppress a result on `kind` alone. In [streaming input mode](/docs/en/agent-sdk/streaming-vs-single-mode), check `origin` to see whether your own prompt started the turn:
  * **Your own prompt**: `origin` is `None` or `{"kind": "human"}`
  * **A background-task notification**: `origin["kind"]` is `"task-notification"`. That turn's result can also hold Claude's answer to a message you sent while the turn ran tools.

When several background tasks finish close together, Claude Code can answer their notifications in one turn rather than one turn each. You still receive one `ResultMessage` per notification, in order, each with an `origin` whose `kind` is `"task-notification"`. All but the last have `num_turns` set to `0` and an empty `result`, and the last one carries the turn that answers them all.

The `usage` dict covers the main agent loop only and excludes subagent and other nested or auxiliary model calls. In [streaming input mode](/docs/en/agent-sdk/streaming-vs-single-mode), the values are per-turn. Prefer `model_usage` for token and cost accounting. The `usage` dict contains the following keys when present:

| Key | Type | Description |
| - | - | - |
| `input_tokens` | `int` | Input tokens consumed by the top-level agent loop. [Subagent tokens aren't included](/docs/en/agent-sdk/cost-tracking#get-the-total-cost-of-a-query); use `model_usage` for whole-tree accounting. |
| `output_tokens` | `int` | Output tokens generated by the top-level agent loop. Subagent tokens aren't included. |
| `cache_creation_input_tokens` | `int` | Tokens used to create new cache entries. |
| `cache_read_input_tokens` | `int` | Tokens read from existing cache entries. |

The `model_usage` dict maps model names to per-model usage. It covers every model call made through the query pipeline: the main loop, subagents, and internal calls such as compaction and Workflow agents. Some helper calls outside that pipeline, such as token-counting requests, are excluded from `model_usage`. Treat `model_usage` as an [estimate](/docs/en/agent-sdk/cost-tracking#estimates-not-billing). For authoritative billing, see [Manage costs for your organization](/docs/en/costs#manage-costs-for-your-organization).

In [streaming input mode](/docs/en/agent-sdk/streaming-vs-single-mode), `model_usage` and `total_cost_usd` are cumulative across turns, so read the latest result rather than summing across results. A call that resumes a session also counts the [totals restored from the session's earlier calls](/docs/en/agent-sdk/cost-tracking#accumulate-costs-across-multiple-calls). See [Track costs in streaming input mode](/docs/en/agent-sdk/cost-tracking#track-costs-in-streaming-input-mode) for resets and [Recover totals after a session crash](/docs/en/agent-sdk/cost-tracking#recover-totals-after-a-session-crash) for zeroed results.

Each value in `model_usage` is a `ModelUsage` TypedDict, imported via `from claude_agent_sdk.types import ModelUsage`. Its keys use camelCase because the SDK passes the value through unmodified from the underlying CLI process, matching the TypeScript [`ModelUsage`](/docs/en/agent-sdk/typescript#modelusage) type:

| Key | Type | Description |
| - | - | - |
| `inputTokens` | `int` | Input tokens for this model. |
| `outputTokens` | `int` | Output tokens for this model. |
| `cacheReadInputTokens` | `int` | Cache read tokens for this model. |
| `cacheCreationInputTokens` | `int` | Cache creation tokens for this model. |
| `webSearchRequests` | `int` | Web search requests made by this model. |
| `thinkingTokens` | `int` | Thinking tokens generated by this model, already counted in `outputTokens`. Absent until a turn runs on a Claude Code version that records it, and not declared on the TypedDict, so read it with `.get()`. Requires Python Agent SDK 0.2.150 or later, whose bundled CLI records it. |
| `costUSD` | `float` | Estimated cost in USD for this model, computed client-side. See [Track cost and usage](/docs/en/agent-sdk/cost-tracking) for billing caveats. |
| `contextWindow` | `int` | Context window size for this model. |
| `maxOutputTokens` | `int` | Maximum output token limit for this model. |
| `canonicalModel` | `str` | Canonical model ID used for the pricing lookup. May differ from the raw model string the entry is keyed by, such as a provider-specific ID or alias. Not always present. |
| `provider` | `str` | API provider that served this model, such as `firstParty`, `bedrock`, `vertex`, `foundry`, `anthropicAws`, `mantle`, or `gateway`. Not always present. |
| `costBasis` | `str` | Price table that priced this model's latest request: `list` for list price, `managed` for a [`modelPricing`](/docs/en/settings-reference#modelpricing) table, or `unknown` when neither matched the model ID. Not always present, and not declared on the TypedDict, so read it with `.get()`. Requires Claude Code v2.1.246 or later. |

### `StreamEvent`

Stream event for partial message updates during streaming. Only received when `include_partial_messages=True` in `ClaudeAgentOptions`. Import via `from claude_agent_sdk.types import StreamEvent`.

```python theme={null}
@dataclass
class StreamEvent:
    uuid: str
    session_id: str
    event: dict[str, Any]  # The raw Claude API stream event
    parent_tool_use_id: str | None = None
```

| Field | Type | Description |
| :- | :- | :- |
| `uuid` | `str` | Unique identifier for this event |
| `session_id` | `str` | Session identifier |
| `event` | `dict[str, Any]` | The raw Claude API stream event data |
| `parent_tool_use_id` | `str \| None` | Always `None`. Stream events are emitted for the main session only. For subagent attribution, use complete messages such as [`AssistantMessage`](#assistantmessage) |

### `RateLimitEvent`

Emitted when rate limit status changes (for example, from `"allowed"` to `"allowed_warning"`). Use this to warn users before they hit a hard limit, or to back off when status is `"rejected"`.

```python theme={null}
@dataclass
class RateLimitEvent:
    rate_limit_info: RateLimitInfo
    uuid: str
    session_id: str
```

| Field | Type | Description |
| :- | :- | :- |
| `rate_limit_info` | [`RateLimitInfo`](#ratelimitinfo) | Current rate limit state |
| `uuid` | `str` | Unique event identifier |
| `session_id` | `str` | Session identifier |

### `RateLimitInfo`

Rate limit state carried by [`RateLimitEvent`](#ratelimitevent).

```python theme={null}
RateLimitStatus = Literal["allowed", "allowed_warning", "rejected"]
RateLimitType = Literal[
    "five_hour", "seven_day", "seven_day_opus", "seven_day_sonnet", "overage"
]


@dataclass
class RateLimitInfo:
    status: RateLimitStatus
    resets_at: int | None = None
    rate_limit_type: RateLimitType | None = None
    utilization: float | None = None
    overage_status: RateLimitStatus | None = None
    overage_resets_at: int | None = None
    overage_disabled_reason: str | None = None
    raw: dict[str, Any] = field(default_factory=dict)
```

| Field | Type | Description |
| :- | :- | :- |
| `status` | `RateLimitStatus` | Current status, one of `"allowed"`, `"allowed_warning"`, or `"rejected"`. `"allowed_warning"` means approaching the limit; `"rejected"` means the limit was hit |
| `resets_at` | `int \| None` | Unix timestamp when the rate limit window resets |
| `rate_limit_type` | `RateLimitType \| None` | Which rate limit window applies |
| `utilization` | `float \| None` | Fraction of the rate limit consumed (0.0 to 1.0) |
| `overage_status` | `RateLimitStatus \| None` | Status of pay-as-you-go overage usage, if applicable |
| `overage_resets_at` | `int \| None` | Unix timestamp when the overage window resets |
| `overage_disabled_reason` | `str \| None` | Why overage is unavailable, if status is `"rejected"` |
| `raw` | `dict[str, Any]` | Full raw dict from the CLI, including fields not modeled above |

### `ConversationResetMessage`

Emitted when the conversation is replaced without ending the connection, such as after `/clear`. See [Track costs in streaming input mode](/docs/en/agent-sdk/cost-tracking#track-costs-in-streaming-input-mode) for how a reset affects the running totals on later `ResultMessage` objects. Requires Python Agent SDK 0.2.137 or later.

```python theme={null}
@dataclass
class ConversationResetMessage:
    new_conversation_id: str
    uuid: str
    session_id: str
```

| Field | Type | Description |
| :- | :- | :- |
| `new_conversation_id` | `str` | Opaque identifier for the fresh conversation, separate from the new `session_id` |
| `uuid` | `str` | Unique message identifier |
| `session_id` | `str` | ID of the session that was reset. Read the new `session_id` from the `ResultMessage` of the `/clear` turn |

### `TaskStartedMessage`

Emitted when a background task starts. A background task is anything tracked outside the main turn, such as a backgrounded Bash command, a [Monitor](#monitor) watch, a subagent spawned via the Agent tool, or a remote agent. This naming is unrelated to the `Task`-to-`Agent` tool rename.

```python theme={null}
@dataclass
class TaskStartedMessage(SystemMessage):
    task_id: str
    description: str
    uuid: str
    session_id: str
    tool_use_id: str | None = None
    task_type: str | None = None
```

| Field | Type | Description |
| :- | :- | :- |
| `task_id` | `str` | Unique identifier for the task |
| `description` | `str` | Description of the task |
| `uuid` | `str` | Unique message identifier |
| `session_id` | `str` | Session identifier |
| `tool_use_id` | `str \| None` | Associated tool use ID |
| `task_type` | `str \| None` | Which kind of background task, such as `"local_bash"` for background Bash and Monitor watches, `"local_agent"` for subagents, `"mcp_task"` for [background MCP tool calls](/docs/en/mcp#automatic-backgrounding-of-long-tool-calls), or `"remote_agent"` |

### `TaskUsage`

Token and timing data for a background task.

```python theme={null}
class TaskUsage(TypedDict):
    total_tokens: int
    tool_uses: int
    duration_ms: int
```

### `TaskProgressMessage`

Emitted periodically with progress updates for a running background task.

```python theme={null}
@dataclass
class TaskProgressMessage(SystemMessage):
    task_id: str
    description: str
    usage: TaskUsage
    uuid: str
    session_id: str
    tool_use_id: str | None = None
    last_tool_name: str | None = None
```

| Field | Type | Description |
| :- | :- | :- |
| `task_id` | `str` | Unique identifier for the task |
| `description` | `str` | Current status description |
| `usage` | `TaskUsage` | Tool calls, elapsed time, and tokens. For a subagent, the `total_tokens` value covers its latest API request |
| `uuid` | `str` | Unique message identifier |
| `session_id` | `str` | Session identifier |
| `tool_use_id` | `str \| None` | Associated tool use ID |
| `last_tool_name` | `str \| None` | Name of the last tool the task used |

### `TaskNotificationMessage`

Emitted when a background task completes, fails, or is stopped. Background tasks include `run_in_background` Bash commands, Monitor watches, and background subagents.

```python theme={null}
@dataclass
class TaskNotificationMessage(SystemMessage):
    task_id: str
    status: TaskNotificationStatus  # "completed" | "failed" | "stopped"
    output_file: str
    summary: str
    uuid: str
    session_id: str
    tool_use_id: str | None = None
    usage: TaskUsage | None = None
```

| Field | Type | Description |
| :- | :- | :- |
| `task_id` | `str` | Unique identifier for the task |
| `status` | `TaskNotificationStatus` | One of `"completed"`, `"failed"`, or `"stopped"` |
| `output_file` | `str` | Path to the task output file |
| `summary` | `str` | Summary of the task result |
| `uuid` | `str` | Unique message identifier |
| `session_id` | `str` | Session identifier |
| `tool_use_id` | `str \| None` | Associated tool use ID |
| `usage` | `TaskUsage \| None` | Tool calls, elapsed time, and tokens. For a subagent, the `total_tokens` value covers its final API request |

To show how long a shell command ran, read the milliseconds from the notification's `data` dict: `message.data.get("duration_ms")`. The CLI omits the key for a command it couldn't time, such as one that failed to start. Requires Claude Code v2.1.334 or later.

When the CLI [moves a long MCP tool call to the background](/docs/en/mcp#automatic-backgrounding-of-long-tool-calls), the tool result for that call holds only a placeholder and the call's real result arrives in this message. On a `"completed"` notification for such a call, the CLI adds a `resource_links` key listing the files the tool returned by reference, with the same entries and limits as the `resourceLinks` key on [`UserMessage.tool_use_result`](#usermessage). The `resource_links` key requires Python Agent SDK 0.2.150 or later and Claude Code v2.1.257 or later; the CLI bundled with that SDK version satisfies the Claude Code requirement.

The dataclass has no field for `resource_links`. Read it from the `data` dict the message inherits from [`SystemMessage`](#systemmessage): `message.data.get("resource_links")`. Match the notification to the call with `tool_use_id`. The CLI omits the key when the result had no links and on notifications for tasks that aren't MCP tool calls.

## Content Block Types

### `ContentBlock`

Union type of all content blocks.

```python theme={null}
ContentBlock = (
    TextBlock
    | ThinkingBlock
    | ToolUseBlock
    | ToolResultBlock
    | ServerToolUseBlock
    | ServerToolResultBlock
)
```

### `TextBlock`

Text content block.

```python theme={null}
@dataclass
class TextBlock:
    text: str
```

### `ThinkingBlock`

Thinking content block (for models with thinking capability).

```python theme={null}
@dataclass
class ThinkingBlock:
    thinking: str
    signature: str
```

### `ToolUseBlock`

Tool use request block.

```python theme={null}
@dataclass
class ToolUseBlock:
    id: str
    name: str
    input: dict[str, Any]
```

### `ToolResultBlock`

Tool execution result block.

```python theme={null}
@dataclass
class ToolResultBlock:
    tool_use_id: str
    content: str | list[dict[str, Any]] | None = None
    is_error: bool | None = None
```

## Error Types

The types below define what your code catches. For entries keyed to the error messages these types raise, with the cause and fix for each, see [Troubleshooting](/docs/en/agent-sdk/troubleshooting).

### `ClaudeSDKError`

Base exception class for all SDK errors.

```python theme={null}
class ClaudeSDKError(Exception):
    """Base error for Claude SDK."""
```

When a single-shot `query()` ends with an error result, for example a turn-limit error, the SDK raises a [`ResultError`](#resulterror).

### `CLINotFoundError`

Raised when Claude Code CLI is not installed or not found.

```python theme={null}
class CLINotFoundError(CLIConnectionError):
    def __init__(
        self, message: str = "Claude Code not found", cli_path: str | None = None
    ):
        """
        Args:
            message: Error message (default: "Claude Code not found")
            cli_path: Optional path to the CLI that was not found
        """
```

### `CLIConnectionError`

Raised when connection to Claude Code fails.

```python theme={null}
class CLIConnectionError(ClaudeSDKError):
    """Failed to connect to Claude Code."""
```

### `ProcessError`

Raised when the Claude Code process fails.

```python theme={null}
class ProcessError(ClaudeSDKError):
    def __init__(
        self, message: str, exit_code: int | None = None, stderr: str | None = None
    ):
        self.exit_code = exit_code
        self.stderr = stderr
```

### `ResultError`

Raised when the Claude Code process exits because the run ended with an error [result message](#resultmessage), such as a turn-limit error or an API error. `ResultError` subclasses `ProcessError`, so an existing `except ProcessError` handler also catches it. Its attributes carry the fields of that result message, so you can branch on why the run failed without parsing the message text. Requires Python Agent SDK 0.2.140 or later.

```python theme={null}
class ResultError(ProcessError):
    subtype: str | None  # "error_max_turns", "error_during_execution", ...; "success" when the run ended on a failed request
    errors: list[str]  # an empty list when the result message reported none
    result: str | None
    api_error_status: int | None
    terminal_reason: str | None  # "max_turns", "api_error", ...; check after data["stop_reason"], before subtype
    session_id: str | None
    data: dict[str, Any]  # the raw result message payload
```

To tell failures apart, check `data["stop_reason"]` first, then `terminal_reason`, then `subtype`. A declined response has `stop_reason` `"refusal"`, usually with `subtype` `"success"`; its `terminal_reason` doesn't single it out and can read `"completed"` or `"api_error"`. A failed final request has `subtype` `"success"` and its cause in `terminal_reason`, such as `"api_error"` for an API error. When the run hits a limit you set, such as `max_turns` or `max_budget_usd`, you get an `error_*` subtype.

### `CLIJSONDecodeError`

Raised when JSON parsing fails, or when one message from the CLI is longer than `max_buffer_size`. To raise the limit and pick up the stopped work, see [Large tool calls and results](/docs/en/agent-sdk/troubleshooting#large-tool-calls-and-results).

```python theme={null}
class CLIJSONDecodeError(ClaudeSDKError):
    def __init__(self, line: str, original_error: Exception):
        """
        Args:
            line: The line that failed to parse
            original_error: The original JSON decode exception
        """
        self.line = line
        self.original_error = original_error
```

## Hook Types

For a comprehensive guide on using hooks with examples and common patterns, see the [Hooks guide](/docs/en/agent-sdk/hooks).

### `HookEvent`

Hook event types the Python SDK supports. For the additional events the TypeScript SDK supports, see the [hook availability table](/docs/en/agent-sdk/hooks#available-hooks).

```python theme={null}
HookEvent = Literal[
    "PreToolUse",  # Called before tool execution
    "PostToolUse",  # Called after a tool call succeeds
    "PostToolUseFailure",  # Called when a tool execution fails
    "UserPromptSubmit",  # Called when a prompt is submitted
    "Stop",  # Called when stopping execution
    "SubagentStop",  # Called when a subagent stops
    "PreCompact",  # Called before message compaction
    "Notification",  # Called for notification events
    "SubagentStart",  # Called when a subagent starts
    "PermissionRequest",  # Called when a permission decision is needed
]
```

### `HookCallback`

Type definition for hook callback functions.

```python theme={null}
HookCallback = Callable[[HookInput, str | None, HookContext], Awaitable[HookJSONOutput]]
```

Parameters:

* `input`: Strongly typed hook input with discriminated unions based on `hook_event_name` (see [`HookInput`](#hookinput))
* `tool_use_id`: Optional tool use identifier (for tool-related hooks)
* `context`: Hook context with additional information

Returns a [`HookJSONOutput`](#hookjsonoutput).

### `HookContext`

Context information passed to hook callbacks.

```python theme={null}
class HookContext(TypedDict):
    signal: Any | None  # Future: abort signal support
```

### `HookMatcher`

Configuration for matching hooks to specific events or tools.

```python theme={null}
@dataclass
class HookMatcher:
    matcher: str | None = (
        None  # Tool name or pattern to match (e.g., "Bash", "Write|Edit")
    )
    hooks: list[HookCallback] = field(
        default_factory=list
    )  # List of callbacks to execute
    timeout: float | None = (
        None  # Timeout in seconds. When omitted, the per-event default applies:
        # 600 for most events, 30 for UserPromptSubmit
    )
    on_failure: Literal["continue", "block"] | None = (
        None  # "block" blocks the action when a callback fails
    )
```

To decide what `on_failure` covers, see [Block the action when a callback fails](/docs/en/agent-sdk/hooks#block-the-action-when-a-callback-fails).

### `HookInput`

Union type of all hook input types. The actual type depends on the `hook_event_name` field.

```python theme={null}
HookInput = (
    PreToolUseHookInput
    | PostToolUseHookInput
    | PostToolUseFailureHookInput
    | UserPromptSubmitHookInput
    | StopHookInput
    | SubagentStopHookInput
    | PreCompactHookInput
    | NotificationHookInput
    | SubagentStartHookInput
    | PermissionRequestHookInput
)
```

### `BaseHookInput`

Base fields present in all hook input types.

```python theme={null}
class BaseHookInput(TypedDict):
    session_id: str
    transcript_path: str
    cwd: str
    permission_mode: NotRequired[str]
    prompt_id: NotRequired[str]
    effort: NotRequired[HookEffort]
```

| Field | Type | Description |
| :- | :- | :- |
| `session_id` | `str` | Current session identifier |
| `transcript_path` | `str` | Path to the session transcript file |
| `cwd` | `str` | Current working directory |
| `permission_mode` | `str` (optional) | Current permission mode |
| `prompt_id` | `str` (optional) | UUID of the user prompt being processed |
| `effort` | `HookEffort` (optional) | [Effort level](/docs/en/hooks#common-input-fields) when the hook runs, such as `{"level": "high"}` |

### `PreToolUseHookInput`

Input data for `PreToolUse` hook events.

```python theme={null}
class PreToolUseHookInput(BaseHookInput):
    hook_event_name: Literal["PreToolUse"]
    tool_name: str
    tool_input: dict[str, Any]
    tool_use_id: str
    agent_id: NotRequired[str]
    agent_type: NotRequired[str]
```

| Field | Type | Description |
| :- | :- | :- |
| `hook_event_name` | `Literal["PreToolUse"]` | Always "PreToolUse" |
| `tool_name` | `str` | Name of the tool about to be executed |
| `tool_input` | `dict[str, Any]` | Input parameters for the tool |
| `tool_use_id` | `str` | Unique identifier for this tool use |
| `agent_id` | `str` (optional) | Subagent identifier, present when the hook fires inside a subagent |
| `agent_type` | `str` (optional) | Subagent type, present when the hook fires inside a subagent |

### `PostToolUseHookInput`

Input data for `PostToolUse` hook events.

```python theme={null}
class PostToolUseHookInput(BaseHookInput):
    hook_event_name: Literal["PostToolUse"]
    tool_name: str
    tool_input: dict[str, Any]
    tool_response: Any
    tool_use_id: str
    duration_ms: NotRequired[int]
    agent_id: NotRequired[str]
    agent_type: NotRequired[str]
```

| Field | Type | Description |
| :- | :- | :- |
| `hook_event_name` | `Literal["PostToolUse"]` | Always "PostToolUse" |
| `tool_name` | `str` | Name of the tool that was executed |
| `tool_input` | `dict[str, Any]` | Input parameters that were used |
| `tool_response` | `Any` | Response from the tool execution |
| `tool_use_id` | `str` | Unique identifier for this tool use |
| `duration_ms` | `int` (optional) | Tool execution time in milliseconds |
| `agent_id` | `str` (optional) | Subagent identifier, present when the hook fires inside a subagent |
| `agent_type` | `str` (optional) | Subagent type, present when the hook fires inside a subagent |

### `PostToolUseFailureHookInput`

Input data for `PostToolUseFailure` hook events. Called when a tool execution fails.

```python theme={null}
class PostToolUseFailureHookInput(BaseHookInput):
    hook_event_name: Literal["PostToolUseFailure"]
    tool_name: str
    tool_input: dict[str, Any]
    tool_use_id: str
    error: str
    is_interrupt: NotRequired[bool]
    duration_ms: NotRequired[int]
    agent_id: NotRequired[str]
    agent_type: NotRequired[str]
```

| Field | Type | Description |
| :- | :- | :- |
| `hook_event_name` | `Literal["PostToolUseFailure"]` | Always "PostToolUseFailure" |
| `tool_name` | `str` | Name of the tool that failed |
| `tool_input` | `dict[str, Any]` | Input parameters that were used |
| `tool_use_id` | `str` | Unique identifier for this tool use |
| `error` | `str` | Error message from the failed execution |
| `is_interrupt` | `bool` (optional) | True when the failure reached Claude Code as an abort rather than as an error the tool reported. Cancelling a running tool with `interrupt()` does not fire this hook; the tool result carries the interruption message instead |
| `duration_ms` | `int` (optional) | Tool execution time in milliseconds |
| `agent_id` | `str` (optional) | Subagent identifier, present when the hook fires inside a subagent |
| `agent_type` | `str` (optional) | Subagent type, present when the hook fires inside a subagent |

### `UserPromptSubmitHookInput`

Input data for `UserPromptSubmit` hook events.

```python theme={null}
class UserPromptSubmitHookInput(BaseHookInput):
    hook_event_name: Literal["UserPromptSubmit"]
    prompt: str
```

| Field | Type | Description |
| :- | :- | :- |
| `hook_event_name` | `Literal["UserPromptSubmit"]` | Always "UserPromptSubmit" |
| `prompt` | `str` | The submitted prompt |

### `StopHookInput`

Input data for `Stop` hook events.

```python theme={null}
class StopHookInput(BaseHookInput):
    hook_event_name: Literal["Stop"]
    stop_hook_active: bool
    last_assistant_message: NotRequired[str]
    background_tasks: NotRequired[list[BackgroundTaskSummary]]
    session_crons: NotRequired[list[SessionCronSummary]]
```

| Field | Type | Description |
| :- | :- | :- |
| `hook_event_name` | `Literal["Stop"]` | Always "Stop" |
| `stop_hook_active` | `bool` | `True` when Claude is already continuing because of a stop hook |
| `last_assistant_message` | `str` (optional) | Text of Claude's last message |
| `background_tasks` | `list[BackgroundTaskSummary]` (optional) | [In-flight background work](/docs/en/hooks#stop-input) in this session |
| `session_crons` | `list[SessionCronSummary]` (optional) | [Session-scoped scheduled tasks](/docs/en/hooks#stop-input) |

### `SubagentStopHookInput`

Input data for `SubagentStop` hook events.

```python theme={null}
class SubagentStopHookInput(BaseHookInput):
    hook_event_name: Literal["SubagentStop"]
    stop_hook_active: bool
    agent_id: str
    agent_transcript_path: str
    agent_type: str
    last_assistant_message: NotRequired[str]
    background_tasks: NotRequired[list[BackgroundTaskSummary]]
    session_crons: NotRequired[list[SessionCronSummary]]
```

| Field | Type | Description |
| :- | :- | :- |
| `hook_event_name` | `Literal["SubagentStop"]` | Always "SubagentStop" |
| `stop_hook_active` | `bool` | `True` when the subagent is already continuing because of a stop hook |
| `agent_id` | `str` | Unique identifier for the subagent |
| `agent_transcript_path` | `str` | Path to the subagent's transcript file |
| `agent_type` | `str` | Type of the subagent |
| `last_assistant_message` | `str` (optional) | Text of the subagent's last message |
| `background_tasks` | `list[BackgroundTaskSummary]` (optional) | [In-flight background work](/docs/en/hooks#stop-input) in the parent session |
| `session_crons` | `list[SessionCronSummary]` (optional) | [Session-scoped scheduled tasks](/docs/en/hooks#stop-input) in the parent session |

### `PreCompactHookInput`

Input data for `PreCompact` hook events.

```python theme={null}
class PreCompactHookInput(BaseHookInput):
    hook_event_name: Literal["PreCompact"]
    trigger: Literal["manual", "auto"]
    custom_instructions: str | None
```

| Field | Type | Description |
| :- | :- | :- |
| `hook_event_name` | `Literal["PreCompact"]` | Always "PreCompact" |
| `trigger` | `Literal["manual", "auto"]` | What triggered the compaction |
| `custom_instructions` | `str \| None` | Custom instructions for compaction |

### `NotificationHookInput`

Input data for `Notification` hook events.

```python theme={null}
class NotificationHookInput(BaseHookInput):
    hook_event_name: Literal["Notification"]
    message: str
    title: NotRequired[str]
    notification_type: str
```

| Field | Type | Description |
| :- | :- | :- |
| `hook_event_name` | `Literal["Notification"]` | Always "Notification" |
| `message` | `str` | Notification message content |
| `title` | `str` (optional) | Notification title |
| `notification_type` | `str` | Type of notification |

### `SubagentStartHookInput`

Input data for `SubagentStart` hook events.

```python theme={null}
class SubagentStartHookInput(BaseHookInput):
    hook_event_name: Literal["SubagentStart"]
    agent_id: str
    agent_type: str
```

| Field | Type | Description |
| :- | :- | :- |
| `hook_event_name` | `Literal["SubagentStart"]` | Always "SubagentStart" |
| `agent_id` | `str` | Unique identifier for the subagent |
| `agent_type` | `str` | Type of the subagent |

### `PermissionRequestHookInput`

Input data for `PermissionRequest` hook events. Allows hooks to handle permission decisions programmatically.

```python theme={null}
class PermissionRequestHookInput(BaseHookInput):
    hook_event_name: Literal["PermissionRequest"]
    tool_name: str
    tool_input: dict[str, Any]
    permission_suggestions: NotRequired[list[Any]]
    agent_id: NotRequired[str]
    agent_type: NotRequired[str]
```

| Field | Type | Description |
| :- | :- | :- |
| `hook_event_name` | `Literal["PermissionRequest"]` | Always "PermissionRequest" |
| `tool_name` | `str` | Name of the tool requesting permission |
| `tool_input` | `dict[str, Any]` | Input parameters for the tool |
| `permission_suggestions` | `list[Any]` (optional) | Suggested permission updates from the CLI |
| `agent_id` | `str` (optional) | Subagent identifier, present when the hook fires inside a subagent |
| `agent_type` | `str` (optional) | Subagent type, present when the hook fires inside a subagent |

### `HookJSONOutput`

Union type for hook callback return values.

```python theme={null}
HookJSONOutput = AsyncHookJSONOutput | SyncHookJSONOutput
```

#### `SyncHookJSONOutput`

Synchronous hook output with control and decision fields.

```python theme={null}
class SyncHookJSONOutput(TypedDict):
    # Control fields
    continue_: NotRequired[bool]  # Whether to proceed (default: True)
    suppressOutput: NotRequired[bool]  # Has no effect
    stopReason: NotRequired[str]  # Message when continue is False

    # Decision fields
    decision: NotRequired[Literal["block"]]
    systemMessage: NotRequired[str]  # Warning message for user
    reason: NotRequired[str]  # Reason for the block

    # Hook-specific output
    hookSpecificOutput: NotRequired[HookSpecificOutput]
```

> [!NOTE]
>
> Use `continue_` (with underscore) in Python code. It is automatically converted to `continue` when sent to the CLI.

#### `HookSpecificOutput`

A discriminated union of event-specific `TypedDict` output types. The `hookEventName` field determines which fields are valid. For full details on available fields per hook event, see [Control execution with hooks](/docs/en/agent-sdk/hooks#outputs).

```python theme={null}
class PreToolUseHookSpecificOutput(TypedDict):
    hookEventName: Literal["PreToolUse"]
    permissionDecision: NotRequired[Literal["allow", "deny", "ask", "defer"]]
    permissionDecisionReason: NotRequired[str]
    updatedInput: NotRequired[dict[str, Any]]
    additionalContext: NotRequired[str]


class PostToolUseHookSpecificOutput(TypedDict):
    hookEventName: Literal["PostToolUse"]
    additionalContext: NotRequired[str]
    updatedToolOutput: NotRequired[Any]
    updatedMCPToolOutput: NotRequired[Any]  # MCP tools only. Prefer updatedToolOutput, which works for all tools


class PostToolUseFailureHookSpecificOutput(TypedDict):
    hookEventName: Literal["PostToolUseFailure"]
    additionalContext: NotRequired[str]


class UserPromptSubmitHookSpecificOutput(TypedDict):
    hookEventName: Literal["UserPromptSubmit"]
    additionalContext: NotRequired[str]
    sessionTitle: NotRequired[str]
    suppressOriginalPrompt: NotRequired[bool]


class NotificationHookSpecificOutput(TypedDict):
    hookEventName: Literal["Notification"]
    additionalContext: NotRequired[str]


class SubagentStartHookSpecificOutput(TypedDict):
    hookEventName: Literal["SubagentStart"]
    additionalContext: NotRequired[str]


class PermissionRequestHookSpecificOutput(TypedDict):
    hookEventName: Literal["PermissionRequest"]
    decision: dict[str, Any]


class StopHookSpecificOutput(TypedDict):
    hookEventName: Literal["Stop"]
    additionalContext: NotRequired[str]


class SubagentStopHookSpecificOutput(TypedDict):
    hookEventName: Literal["SubagentStop"]
    additionalContext: NotRequired[str]


HookSpecificOutput = (
    PreToolUseHookSpecificOutput
    | PostToolUseHookSpecificOutput
    | PostToolUseFailureHookSpecificOutput
    | UserPromptSubmitHookSpecificOutput
    | NotificationHookSpecificOutput
    | SubagentStartHookSpecificOutput
    | PermissionRequestHookSpecificOutput
    | StopHookSpecificOutput
    | SubagentStopHookSpecificOutput
    # Types for other events omitted
)
```

#### `AsyncHookJSONOutput`

Async hook output that defers hook execution.

```python theme={null}
class AsyncHookJSONOutput(TypedDict):
    async_: Literal[True]  # Set to True to defer execution
    asyncTimeout: NotRequired[int]  # Timeout in milliseconds
```

> [!NOTE]
>
> Use `async_` (with underscore) in Python code. It is automatically converted to `async` when sent to the CLI.

### Hook Usage Example

This example registers two hooks: one that blocks Bash commands containing `rm -rf /`, and another that logs tool calls. With its [`Bash` matcher](/docs/en/agent-sdk/hooks#matchers), the blocking hook runs on Bash tool calls. The logging hook has no matcher, so it matches every tool.

```python theme={null}
import asyncio
from claude_agent_sdk import query, ClaudeAgentOptions, HookMatcher, HookContext
from typing import Any


async def validate_bash_command(
    input_data: dict[str, Any], tool_use_id: str | None, context: HookContext
) -> dict[str, Any]:
    """Block Bash commands containing rm -rf /."""
    if input_data["tool_name"] == "Bash":
        command = input_data["tool_input"].get("command", "")
        if "rm -rf /" in command:
            return {
                "hookSpecificOutput": {
                    "hookEventName": "PreToolUse",
                    "permissionDecision": "deny",
                    "permissionDecisionReason": "Dangerous command blocked",
                }
            }
    return {}


async def log_tool_use(
    input_data: dict[str, Any], tool_use_id: str | None, context: HookContext
) -> dict[str, Any]:
    """Log tool calls."""
    print(f"Tool used: {input_data.get('tool_name')}")
    return {}


options = ClaudeAgentOptions(
    hooks={
        "PreToolUse": [
            HookMatcher(
                matcher="Bash", hooks=[validate_bash_command], timeout=120
            ),  # 2 min for validation
            HookMatcher(
                hooks=[log_tool_use]
            ),  # Applies to all tools (per-event default timeout)
        ],
        "PostToolUse": [HookMatcher(hooks=[log_tool_use])],
    }
)

async def main():
    async for message in query(prompt="Analyze this codebase", options=options):
        print(message)


asyncio.run(main())
```

## Tool Input/Output Types

Documentation of input/output schemas for built-in Claude Code tools. While the Python SDK doesn't export these as types, they represent the structure of tool inputs and outputs in messages.

Each output shown is the value you read from [`UserMessage.tool_use_result`](#usermessage) for that tool. Key names appear exactly as Claude Code emits them. A key annotated `| None` with a "present when" or "optional" comment is omitted when it doesn't apply.

### Agent

**Tool name:** `Agent`. The previous name `Task` is still accepted as an alias when this tool is available to the session.

The `tools` list in the init [`SystemMessage`](#systemmessage) reports this tool as `Task` for backward compatibility.

**Input:**

```python theme={null}
{
    "description": str,  # A short (3-5 word) description of the task
    "prompt": str,  # The task for the agent to perform
    "subagent_type": str | None,  # The type of specialized agent to use
    "model": "sonnet" | "opus" | "haiku" | "fable" | None,  # Model override for this agent
    "effort": "low" | "medium" | "high" | "xhigh" | "max" | None,  # Reasoning effort for this agent
    "run_in_background": bool | None,  # Default when omitted: your main agent's call runs the new agent in the background, and a subagent's call waits for it
    "name": str | None,  # Name for the spawned agent
    "team_name": str | None,  # Deprecated; ignored
    "mode": "acceptEdits" | "auto" | "bypassPermissions" | "default" | "dontAsk" | "plan" | None,  # Deprecated; ignored. The subagent inheritance rules decide a subagent's permission mode
    "isolation": "worktree" | "remote" | None,  # Isolation mode for the agent's changes
}
```

Launches a new agent to handle complex, multi-step tasks autonomously.

When Claude leaves `run_in_background` out of an `Agent` call, by default your main agent doesn't wait for the new agent and a subagent waits:

* **From your main agent**: the new agent runs in the background, and the result has `status: "async_launched"`. To make your main agent wait for the new agent instead, see [Choose whether Claude waits for subagents](/docs/en/agent-sdk/subagents#choose-whether-claude-waits-for-subagents).
* **From one of your subagents**: the calling subagent [waits for the new agent](/docs/en/sub-agents#let-subagents-spawn-their-own-subagents). The new agent runs in the background instead when its definition sets [`background`](#agentdefinition) to `True`.

Before Python SDK v0.2.169, agents that your subagents started also ran in the background by default. That release is the first to bundle Claude Code v2.1.302 or later.

**Output (status: `"completed"`):**

```python theme={null}
{
    "status": "completed",
    "agentId": str,  # ID of the agent that ran
    "agentType": str | None,  # The subagent type that handled the task
    "content": [  # Result content blocks
        {
            "type": "text",
            "text": str,
            "citations": list | None,
        }
    ],
    "resolvedModel": str | None,  # Model the subagent started on
    "modelsUsed": list[str] | None,  # Models used in order, with consecutive repeats collapsed
    "totalToolUseCount": int,  # Number of tool calls the agent made, excluding SubagentHandback calls
    "totalDurationMs": int,  # Execution duration in milliseconds
    "totalTokens": int,  # Token count from the final API request, not the whole run
    "usage": {  # Token usage statistics
        "input_tokens": int,
        "output_tokens": int,
        "cache_creation_input_tokens": int | None,
        "cache_read_input_tokens": int | None,
        "server_tool_use": {"web_search_requests": int, "web_fetch_requests": int} | None,
        "service_tier": str | None,
        "cache_creation": {"ephemeral_1h_input_tokens": int, "ephemeral_5m_input_tokens": int} | None,
        "inference_geo": str | None,
        "speed": str | None,
        "iterations": Any | None,
        "output_tokens_details": {"thinking_tokens": int | None} | None,
        "fallback_credit": Any | None,
    },
    "toolStats": {  # Aggregate tool activity for the run
        "readCount": int,
        "searchCount": int,
        "bashCount": int,
        "editFileCount": int,
        "linesAdded": int,
        "linesRemoved": int,
        "otherToolCount": int,
        "frameCount": int | None,
    } | None,
    "prompt": str,  # The prompt the agent ran
    "worktreePath": str | None,  # Present when Claude Code kept the subagent's worktree
    "worktreeBranch": str | None,  # Present when Claude Code created that worktree with git
}
```

**Output (status: `"async_launched"`):**

```python theme={null}
{
    "status": "async_launched",
    "isAsync": bool | None,  # True on background launches
    "agentId": str,  # ID of the launched agent
    "description": str,  # The task description
    "resolvedModel": str | None,  # Model in use at the backgrounding transition
    "modelsUsed": list[str] | None,  # Models used before backgrounding, in order, with consecutive repeats collapsed
    "prompt": str,  # The prompt the agent runs
    "outputFile": str,  # Path to the task output file
    "canReadOutputFile": bool | None,  # Whether the output file can be read directly
}
```

**Output (status: `"remote_launched"`):**

```python theme={null}
{
    "status": "remote_launched",
    "taskId": str,  # ID of the dispatched task
    "sessionUrl": str,  # Link to the cloud session
    "description": str,  # The task description
    "prompt": str,  # The prompt the agent runs
    "outputFile": str,  # File path where the agent's output is written
}
```

Returns the result from the subagent. The output is discriminated on the `status` field: `"completed"` for finished tasks, `"async_launched"` for background tasks, and `"remote_launched"` for tasks Claude Code dispatched to a cloud session, where `sessionUrl` links to that session and `taskId` identifies it. If Claude Code [kept the subagent's isolated worktree](/docs/en/worktrees#isolate-subagents-with-worktrees), `worktreePath` on the `completed` variant is where to find it, and `worktreeBranch` is its branch when Claude Code created the worktree with git.

On the `completed` variant, `resolvedModel` names the model the subagent started on, which can differ from the requested `model` input when [`availableModels`](/docs/en/model-config#restrict-model-selection) or another override applies. This field requires Claude Code v2.1.174 or later. On the `async_launched` variant, `resolvedModel` names the model in use when the agent moved to the background, so a swap that happened before backgrounding is reflected there. The `modelsUsed` field on both variants lists the models used in order, with consecutive repeats collapsed; it's set only when the model was swapped mid-run. `modelsUsed` and the backgrounding-time `resolvedModel` behavior require Claude Code v2.1.212 or later.

Claude Code fills `usage` and `totalTokens` from the subagent's final API request, not from the whole run. When present, `thinking_tokens` under `output_tokens_details` in `usage` is the number of that request's output tokens that were thinking tokens. The `output_tokens_details` key requires Python SDK v0.2.136 or later, which bundles Claude Code v2.1.228. The `fallback_credit` key requires Python SDK v0.2.162 or later, which bundles Claude Code v2.1.285.

### AskUserQuestion

**Tool name:** `AskUserQuestion`

Asks the user clarifying questions during execution. See [Handle approvals and user input](/docs/en/agent-sdk/user-input#handle-clarifying-questions) for usage details.

**Input:**

```python theme={null}
{
    "questions": [  # Questions to ask the user (1-4 questions)
        {
            "question": str,  # The complete question to ask the user
            "header": str,  # Very short label displayed as a chip/tag (max 12 chars)
            "options": [  # The available choices (2-4 options)
                {
                    "label": str,  # Display text for this option (1-5 words)
                    "description": str,  # Explanation of what this option means
                    "preview": str | None,  # Preview content rendered when the option is focused
                }
            ],
            "multiSelect": bool,  # Set to true to allow multiple selections
        }
    ],
    "answers": dict[str, str] | None,
    # User answers populated by the permission system. Multi-select
    # answers are a comma-joined string of the selected labels; a
    # list of labels is accepted on input and coerced to that form
    "annotations": dict[str, dict] | None,
    # Per-question annotations from the user, keyed by question text.
    # Each value can carry "preview" (the selected option's preview
    # content) and "notes" (free-text notes on the selection)
    "metadata": dict | None,  # Analytics metadata, such as {"source": "remember"}; not displayed to the user
}
```

**Output:**

```python theme={null}
{
    "questions": [  # The questions that were asked
        {
            "question": str,
            "header": str,
            "options": [{"label": str, "description": str, "preview": str | None}],
            "multiSelect": bool,
        }
    ],
    "answers": dict[str, str],  # Maps question text to answer string
    # Multi-select answers are comma-separated
    "response": str | None,
    # Freeform reply typed instead of answering the questions; when set,
    # Claude receives "The user responded: ..." in place of the answer list
    "annotations": dict[str, dict] | None,  # Per-question "preview" and "notes" from the user's selections
    "afkTimeoutMs": int | None,  # Set when the dialog auto-resolved after this many milliseconds of user inactivity; absent when the user answered
}
```

### Bash

**Tool name:** `Bash`

For what sets the foreground ceiling, see [Timeout and output limits](/docs/en/tools-reference#timeout-and-output-limits). For the background time limit, see [Time limit for background commands](/docs/en/tools-reference#time-limit-for-background-commands).

**Input:**

```python theme={null}
{
    "command": str,  # The command to execute
    "timeout": int | None,  # Milliseconds. Foreground: capped at 600000 by default, higher values are clamped. With run_in_background (Claude Code v2.1.285 or later): the background time limit, 1800000 when omitted, capped at 7200000 unless raised
    "description": str | None,  # Clear, concise description (5-10 words)
    "run_in_background": bool | None,  # Set to true to run in background
}
```

**Output:**

```python theme={null}
{
    "stdout": str,  # The command's output; stdout and stderr arrive merged into this one interleaved stream
    "stderr": str,  # Notices the tool itself adds, not the command's stderr
    "interrupted": bool,  # Whether the command was interrupted
    "isImage": bool | None,  # Whether stdout contains image data
    "backgroundTaskId": str | None,  # ID of the background task if command is running in background
}
```

### Monitor

**Tool name:** `Monitor`

Runs a background source and delivers each event to Claude so it can react without polling: `command` runs a script and emits one event per stdout line, and `ws` opens a WebSocket and emits one event per text frame. Provide exactly one of `command` or `ws`.

The `ws` source requires Claude Code v2.1.195 or later. When Monitor runs a command, it follows the same permission rules as Bash. See the [Monitor tool reference](/docs/en/tools-reference#monitor-tool) for WebSocket permissions, behavior, and provider availability.

**Input:**

```python theme={null}
{
    "command": str | None,  # Shell script; each stdout line is an event, exit ends the watch
    "ws": dict | None,  # WebSocket source: {"url": str, "protocols": list[str] | None}; each text frame is an event
    "description": str,  # Short description shown in notifications
    "timeout_ms": int | None,  # Deadline in milliseconds (default 300000, max 3600000; the effective deadline is at most 1800000)
}
```

**Output:**

```python theme={null}
{
    "taskId": str,  # ID of the background monitor task
    "timeoutMs": int,  # The watch's effective deadline in milliseconds
    "persistent": bool | None,  # False: every watch has a deadline
    "keptInSandboxByCheck": bool | None,
}
```

### Edit

**Tool name:** `Edit`

**Input:**

```python theme={null}
{
    "file_path": str,  # The absolute path to the file to modify
    "old_string": str,  # The text to replace
    "new_string": str,  # The text to replace it with
    "replace_all": bool | None,  # Replace all occurrences (default False)
}
```

**Output:**

```python theme={null}
{
    "filePath": str,  # The file that was edited
    "oldString": str,  # The text that was replaced
    "newString": str,  # The text that replaced it
    "originalFile": str | None,  # File contents before the edit
    "structuredPatch": [  # Diff hunks for the change
        {
            "oldStart": int,
            "oldLines": int,
            "newStart": int,
            "newLines": int,
            "lines": list[str],
        }
    ],
    "userModified": bool,  # Whether the user changed the proposed edit before accepting it
    "replaceAll": bool,  # Whether all occurrences were replaced
    "gitDiff": {  # Optional git diff summary for the file
        "filename": str,
        "status": "modified" | "added",
        "additions": int,
        "deletions": int,
        "changes": int,
        "patch": str,
        "repository": str | None,  # GitHub owner/repo when available
    } | None,
}
```

### Read

**Tool name:** `Read`

**Input:**

```python theme={null}
{
    "file_path": str,  # The absolute path to the file to read
    "offset": int | None,  # The line number to start reading from
    "limit": int | None,  # The number of lines to read
}
```

The output takes one of the following shapes depending on what Claude read. Check the `type` key to tell them apart.

**Output (type: `"text"`):**

```python theme={null}
{
    "type": "text",
    "file": {
        "filePath": str,  # The file that was read
        "content": str,  # The returned content
        "numLines": int,  # Number of lines in the returned content
        "startLine": int,  # Line number the content starts at
        "totalLines": int,  # Total number of lines in the file
        "truncatedByTokenCap": bool | None,  # Present and True when a whole-file read exceeded the token cap and content is the first page
    },
}
```

**Output (type: `"image"`):**

```python theme={null}
{
    "type": "image",
    "file": {
        "base64": str,  # Base64-encoded image data
        "type": "image/jpeg" | "image/png" | "image/gif" | "image/webp",  # Image MIME type
        "originalSize": int,  # Original file size in bytes
        "dimensions": {  # Optional sizing info for coordinate mapping
            "originalWidth": int | None,  # Optional; original width in pixels
            "originalHeight": int | None,  # Optional; original height in pixels
            "displayWidth": int | None,  # Optional; width after resizing
            "displayHeight": int | None,  # Optional; height after resizing
        } | None,
    },
}
```

**Output (type: `"notebook"`):**

```python theme={null}
{
    "type": "notebook",
    "file": {
        "filePath": str,  # The notebook that was read
        "cells": list,  # Notebook cells
    },
}
```

**Output (type: `"pdf"`):**

```python theme={null}
{
    "type": "pdf",
    "file": {
        "filePath": str,  # The PDF that was read
        "base64": str,  # Base64-encoded PDF data
        "originalSize": int,  # File size in bytes
    },
}
```

**Output (type: `"parts"`):**

```python theme={null}
{
    "type": "parts",
    "file": {
        "filePath": str,  # The PDF that was read
        "originalSize": int,  # File size in bytes
        "count": int,  # Number of pages extracted as images
        "outputDir": str,  # Extraction directory; read the page images from the ToolResultBlock content
    },
    "firstPage": int | None,  # Optional document page number of the first extracted page
}
```

**Output (type: `"file_unchanged"`), before Claude Code v2.1.317:**

```python theme={null}
{
    "type": "file_unchanged",  # The file is unchanged since Claude last read it in this session, so the content isn't repeated
    "file": {
        "filePath": str,
    },
    "source": "seeded" | None,  # Present when the earlier copy came from a CLAUDE.md or memory file loaded at startup rather than a Read call
}
```

### Write

**Tool name:** `Write`

**Input:**

```python theme={null}
{
    "file_path": str,  # The absolute path to the file to write
    "content": str,  # The content to write to the file
}
```

**Output:**

```python theme={null}
{
    "type": "create" | "update",  # Whether the write created a new file or overwrote an existing one
    "filePath": str,  # The file that was written
    "content": str,  # The content that was written
    "structuredPatch": [  # Diff hunks; empty for a new file, when nothing changed, or when Claude Code skipped the diff
        {
            "oldStart": int,
            "oldLines": int,
            "newStart": int,
            "newLines": int,
            "lines": list[str],
        }
    ],
    "originalFile": str | None,  # Previous content; None for a new file or when the previous content was too large to include
    "gitDiff": {  # Optional git diff summary for the file
        "filename": str,
        "status": "modified" | "added",
        "additions": int,
        "deletions": int,
        "changes": int,
        "patch": str,
        "repository": str | None,  # GitHub owner/repo when available
    } | None,
    "userModified": bool | None,  # Optional; whether the user edited the proposed content before accepting it
}
```

### Glob

**Tool name:** `Glob`

**Input:**

```python theme={null}
{
    "pattern": str,  # The glob pattern to match files against
    "path": str | None,  # The directory to search in (defaults to cwd)
}
```

**Output:**

```python theme={null}
{
    "durationMs": int,  # Time taken to run the search, in milliseconds
    "numFiles": int,  # Number of paths returned, after any truncation
    "filenames": list[str],  # Matching file paths
    "truncated": bool,  # Whether the results were truncated at the 100-file limit
    "totalMatches": int | None,  # Optional total number of matching files before truncation; a lower bound when countIsComplete is False
    "countIsComplete": bool | None,  # Optional; whether totalMatches is exact
    "stoppedByMessage": bool | None,  # True when a message sent to Claude stopped the search; requires Claude Code v2.1.354 or later
}
```

`totalMatches` and `countIsComplete` require Claude Code v2.1.191 or later.

### Grep

**Tool name:** `Grep`

**Input:**

```python theme={null}
{
    "pattern": str,  # The regular expression pattern
    "path": str | None,  # File or directory to search in
    "glob": str | None,  # Glob pattern to filter files
    "type": str | None,  # File type to search
    "output_mode": str | None,  # "content", "files_with_matches", or "count"
    "-i": bool | None,  # Case insensitive search
    "-n": bool | None,  # Show line numbers
    "-B": int | None,  # Lines to show before each match
    "-A": int | None,  # Lines to show after each match
    "-C": int | None,  # Lines to show before and after
    "context": int | None,  # Lines to show before and after; -C is an alias
    "-o": bool | None,  # Print only the matched parts of each line
    "head_limit": int | None,  # Limit output to first N lines/entries
    "offset": int | None,  # Skip first N lines/entries before applying head_limit
    "multiline": bool | None,  # Enable multiline mode
}
```

**Output:**

```python theme={null}
{
    "mode": "content" | "files_with_matches" | "count" | None,  # The output mode that was used
    "numFiles": int,  # Number of files in the result; always 0 in content mode
    "filenames": list[str],  # Matching files in files_with_matches mode; empty in the other modes
    "content": str | None,  # Matching lines in content mode, or per-file counts in count mode
    "numLines": int | None,  # Number of lines in content, present in content mode
    "numMatches": int | None,  # Total matching lines, present in count mode; total matches when multiline is True and the pattern can match a line break
    "totalFiles": int | None,  # Optional total before head_limit and offset, in files_with_matches mode
    "totalLines": int | None,  # Optional total before head_limit and offset, in content mode
    "appliedLimit": int | None,  # Present when head_limit truncated the result
    "appliedOffset": int | None,  # Present when an offset was applied
    "timedOut": bool | None,  # When True, the search stopped early, so results may be incomplete
    "stoppedByMessage": bool | None,  # True when a message sent to Claude stopped the search; requires Claude Code v2.1.354 or later
}
```

Grep returns this dict shape in each output mode. Which optional keys are present depends on `output_mode`.

`totalFiles` requires Claude Code v2.1.208 or later. `totalLines` requires Claude Code v2.1.210 or later. `timedOut` requires Claude Code v2.1.317 or later.

### NotebookEdit

**Tool name:** `NotebookEdit`

**Input:**

```python theme={null}
{
    "notebook_path": str,  # Absolute path to the Jupyter notebook
    "cell_id": str | None,  # The ID of the cell to edit
    "new_source": str,  # The new source for the cell
    "cell_type": "code" | "markdown" | None,  # The type of the cell
    "edit_mode": "replace" | "insert" | "delete" | None,  # Edit operation type
}
```

**Output:**

```python theme={null}
{
    "new_source": str,  # The source written to the cell
    "old_source": str | None,  # Previous cell source, present for replace and delete
    "cell_id": str | None,  # ID of the edited cell, when available
    "cell_type": "code" | "markdown",  # The cell type
    "language": str,  # The notebook's programming language
    "edit_mode": str,  # The edit mode that was used
    "error": str | None,  # Empty string; check ToolResultBlock.is_error for failures
    "notebook_path": str,  # The notebook file
    "original_file": str,  # Notebook content before the edit
    "updated_file": str,  # Notebook content after the edit
}
```

### WebFetch

**Tool name:** `WebFetch`

**Input:**

```python theme={null}
{
    "url": str,  # The URL to fetch content from
    "prompt": str,  # The prompt to run on the fetched content
    "offset": int | None,  # Number of characters to skip from the start of the page. Requires Python Agent SDK 0.2.164 or later
}
```

**Output:**

```python theme={null}
{
    "bytes": int,  # Size of the fetched content in bytes
    "code": int,  # HTTP response code
    "codeText": str,  # HTTP response code text
    "result": str,  # Answer to the prompt, or page text
    "durationMs": int,  # Time to fetch and process the content, in milliseconds
    "url": str,  # URL that was fetched
}
```

### WebSearch

**Tool name:** `WebSearch`

**Input:**

```python theme={null}
{
    "query": str,  # The search query to use
    "allowed_domains": list[str] | None,  # Only include results from these domains
    "blocked_domains": list[str] | None,  # Never include results from these domains
}
```

**Output:**

```python theme={null}
{
    "query": str,  # The search query
    "results": list[str | {"tool_use_id": str, "content": list[{"title": str, "url": str}]}],
    "durationSeconds": float,  # Search duration in seconds
}
```

### TodoWrite

**Tool name:** `TodoWrite`

> [!NOTE]
>
> The following tools are available by default only on Claude Opus 4.7, Claude Sonnet 4.6, Claude Haiku 4.5, and earlier models. On every other model, including model IDs Claude Code doesn't recognize, they aren't available unless you opt in:
>
> * `TodoWrite`
> * `TaskCreate`
> * `TaskGet`
> * `TaskUpdate`
> * `TaskList`
>
> Wherever the tools are available, Claude Code provides the four Task tools, or `TodoWrite` instead when you set `CLAUDE_CODE_ENABLE_TASKS=0`.
>
> &#xA;This default set applies in Claude Code v2.1.268 and later, which the TypeScript Agent SDK bundles from v0.3.268.
>
> See [Model availability](/docs/en/agent-sdk/todo-tracking#model-availability) to opt in.

**Input:**

```python theme={null}
{
    "todos": [
        {
            "content": str,  # The task description
            "status": "pending" | "in_progress" | "completed",  # Task status
            "activeForm": str,  # Active form of the description
        }
    ]
}
```

**Output:**

```python theme={null}
{
    "oldTodos": [  # The todo list before the update
        {
            "content": str,
            "status": "pending" | "in_progress" | "completed",
            "activeForm": str,
        }
    ],
    "newTodos": [  # The todo list after the update
        {
            "content": str,
            "status": "pending" | "in_progress" | "completed",
            "activeForm": str,
        }
    ],
}
```

### TaskCreate

**Tool name:** `TaskCreate`

**Input:**

```python theme={null}
{
    "subject": str,  # Short task title
    "description": str,  # Detailed task body
    "activeForm": str | None,  # Present-tense label shown while in progress
    "metadata": dict | None,  # Arbitrary caller metadata
}
```

**Output:**

```python theme={null}
{
    "task": {  # Created task with assigned ID
        "id": str,
        "subject": str,
        "description": str | None,  # Optional; the description Claude Code saved
    },
}
```

To display a new task's description, read the `task.description` key, and fall back to the streamed [`tool_use` input](/docs/en/agent-sdk/todo-tracking#monitor-todo-changes) when the key is absent.

The `task.description` key requires Python Agent SDK 0.2.177 or later. If you set the `cli_path` option, use Claude Code v2.1.317 or later.

### TaskUpdate

**Tool name:** `TaskUpdate`

**Input:**

```python theme={null}
{
    "taskId": str,  # ID of the task to patch
    "status": Literal["pending", "in_progress", "completed", "deleted"] | None,
    "subject": str | None,
    "description": str | None,
    "activeForm": str | None,
    "addBlocks": list[str] | None,  # Task IDs this task now blocks
    "addBlockedBy": list[str] | None,  # Task IDs that now block this task
    "owner": str | None,
    "metadata": dict | None,
}
```

**Output:**

```python theme={null}
{
    "success": bool,
    "taskId": str,
    "updatedFields": list[str],  # Names of fields that changed
    "error": str | None,
    "statusChange": {"from": str, "to": str} | None,
}
```

### TaskGet

**Tool name:** `TaskGet`

**Input:**

```python theme={null}
{
    "taskId": str,  # ID of the task to read
}
```

**Output:**

```python theme={null}
{
    "task": {
        "id": str,
        "subject": str,
        "description": str,
        "status": Literal["pending", "in_progress", "completed"],
        "blocks": list[str],
        "blockedBy": list[str],
    } | None,  # None when the ID is not found
}
```

### TaskList

**Tool name:** `TaskList`

**Input:**

```python theme={null}
{}
```

**Output:**

```python theme={null}
{
    "tasks": [
        {
            "id": str,
            "subject": str,
            "status": Literal["pending", "in_progress", "completed"],
            "owner": str | None,
            "blockedBy": list[str],
        }
    ],
}
```

### TaskOutput

Removed in Claude Code v2.1.277. Previously retrieved output from a running or completed background task, with `BashOutput` accepted as an alias; Claude reads a background task's output file with `Read` instead.

A `disallowed_tools` entry or a deny rule that still names either name is ignored without a warning.

### TaskStop

**Tool name:** `TaskStop`. You can still use the previous names `KillShell` and `KillBash` in permission rules, in hook matchers, and in the `tools`, `allowed_tools`, and `disallowed_tools` options.

**Input:**

```python theme={null}
{
    "task_id": str | None,  # The ID of the background task to stop
    "shell_id": str | None,  # Deprecated: use task_id instead
}
```

**Output:**

```python theme={null}
{
    "message": str,  # Status message about the operation
    "task_id": str,  # The ID of the task that was stopped
    "task_type": str,  # The type of the task that was stopped
    "command": str | None,  # The command or description of the stopped task
}
```

### ExitPlanMode

**Tool name:** `ExitPlanMode`

**Input:**

```python theme={null}
{
    "plan": str | None  # Optional; the plan to show the user for approval
}
```

**Output:**

```python theme={null}
{
    "plan": str | None,  # The plan that was presented to the user
    "isAgent": bool,  # True when a subagent called the tool
    "filePath": str | None,  # Present when the plan was saved to a file
    "hasTaskTool": bool | None,  # Optional; whether the Agent tool is available in the current context
    "planWasEdited": bool | None,  # Present and True when the user edited the plan before approving
    "awaitingLeaderApproval": bool | None,  # Present and True when a teammate sent the plan to the team lead for approval
    "requestId": str | None,  # Optional ID of that approval request
}
```

### ListMcpResources

**Tool name:** `ListMcpResourcesTool`

**Input:**

```python theme={null}
{
    "server": str | None  # Optional server name to filter resources by
}
```

The result is a list rather than a dict, so `tool_use_result` holds a `list` for this tool.

**Output:**

```python theme={null}
[  # One entry per resource
    {
        "uri": str,  # Resource URI
        "name": str,  # Resource name
        "mimeType": str | None,  # Optional MIME type
        "description": str | None,  # Optional description
        "server": str,  # Server that provides this resource
    }
]
```

### ReadMcpResource

**Tool name:** `ReadMcpResourceTool`

**Input:**

```python theme={null}
{
    "server": str,  # The MCP server name
    "uri": str,  # The resource URI to read
}
```

**Output:**

```python theme={null}
{
    "contents": [
        {
            "uri": str,  # Resource URI
            "mimeType": str | None,  # Optional MIME type
            "text": str | None,  # Text content, or a note about the binary content
            "blobSavedTo": str | None,  # Present when Claude Code saved binary content to disk; path of the saved file
        }
    ],
    "error": str | None,  # Present when the server couldn't read the resource
}
```

## Build a continuous conversation interface

The following example keeps one `ClaudeSDKClient` connected across turns, so Claude remembers earlier messages. Type `new` to disconnect and reconnect for a fresh session, or `exit` to end the conversation.

```python theme={null}
from claude_agent_sdk import (
    ClaudeSDKClient,
    ClaudeAgentOptions,
    AssistantMessage,
    TextBlock,
)
import asyncio


class ConversationSession:
    """Maintains a single conversation session with Claude."""

    def __init__(self, options: ClaudeAgentOptions | None = None):
        self.client = ClaudeSDKClient(options)
        self.turn_count = 0

    async def start(self):
        await self.client.connect()
        print("Starting conversation session. Claude will remember context.")
        print(
            "Commands: 'exit' to quit, 'interrupt' to stop current task, 'new' for new session"
        )

        while True:
            user_input = input(f"\n[Turn {self.turn_count + 1}] You: ")

            if user_input.lower() == "exit":
                break
            elif user_input.lower() == "interrupt":
                await self.client.interrupt()
                print("Task interrupted!")
                continue
            elif user_input.lower() == "new":
                # Disconnect and reconnect for a fresh session
                await self.client.disconnect()
                await self.client.connect()
                self.turn_count = 0
                print("Started new conversation session (previous context cleared)")
                continue

            # Send message - the session retains all previous messages
            await self.client.query(user_input)
            self.turn_count += 1

            # Process response
            print(f"[Turn {self.turn_count}] Claude: ", end="")
            async for message in self.client.receive_response():
                if isinstance(message, AssistantMessage):
                    for block in message.content:
                        if isinstance(block, TextBlock):
                            print(block.text, end="")
            print()  # New line after response

        await self.client.disconnect()
        print(f"Conversation ended after {self.turn_count} turns.")


async def main():
    options = ClaudeAgentOptions(
        allowed_tools=["Read", "Write", "Bash"], permission_mode="acceptEdits"
    )
    session = ConversationSession(options)
    await session.start()


# Example conversation:
# Turn 1 - You: "Create a file called hello.py"
# Turn 1 - Claude: "I'll create a hello.py file for you..."
# Turn 2 - You: "What's in that file?"
# Turn 2 - Claude: "The hello.py file I just created contains..." (remembers!)
# Turn 3 - You: "Add a main function to it"
# Turn 3 - Claude: "I'll add a main function to hello.py..." (knows which file!)

asyncio.run(main())
```

## Error handling

The following example wraps a `query()` call in handlers for four of the [error types](#error-types) the SDK raises.

This example catches [`ResultError`](#resulterror), which requires Python Agent SDK 0.2.140 or later.

```python theme={null}
import asyncio

from claude_agent_sdk import (
    query,
    CLINotFoundError,
    ProcessError,
    ResultError,
    CLIJSONDecodeError,
)


async def main():
    try:
        async for message in query(prompt="Hello"):
            print(message)
    except CLINotFoundError:
        print(
            "Claude Code CLI not found. Try reinstalling: pip install --force-reinstall claude-agent-sdk"
        )
    # Catch ResultError before ProcessError, which it subclasses. Its message
    # carries the error text. A refusal and a failed final request both usually
    # arrive with subtype "success", so check stop_reason, then terminal_reason.
    except ResultError as e:
        if e.data.get("stop_reason") == "refusal":
            print(f"Model declined to respond: {e}")
        elif e.terminal_reason == "api_error":
            print(f"API request failed: {e}")
        else:
            print(f"Query ended with an error result ({e.terminal_reason or e.subtype}): {e}")
    except ProcessError as e:
        print(f"Process failed with exit code: {e.exit_code}")
    except CLIJSONDecodeError as e:
        print(f"Failed to parse response: {e}")


asyncio.run(main())
```

## Sandbox Configuration

### `SandboxSettings`

Configuration for sandbox behavior. Use this to enable command sandboxing and configure network restrictions programmatically.

```python theme={null}
class SandboxSettings(TypedDict, total=False):
    enabled: bool
    autoAllowBashIfSandboxed: bool
    excludedCommands: list[str]
    allowUnsandboxedCommands: bool
    network: SandboxNetworkConfig
    ignoreViolations: SandboxIgnoreViolations
    enableWeakerNestedSandbox: bool
```

| Property | Type | Default | Description |
| :- | :- | :- | :- |
| `enabled` | `bool` | `False` | Enable sandbox mode for command execution |
| [`autoAllowBashIfSandboxed`](/docs/en/settings-reference#sandbox-autoallowbashifsandboxed) | `bool` | `False` | Auto-approve Bash commands when sandbox is enabled. The `False` default requires Python SDK v0.2.182 or later |
| `excludedCommands` | `list[str]` | `[]` | Commands that bypass sandbox restrictions, such as `["docker *"]`. These run unsandboxed automatically without model involvement; [`sandbox.excludedCommands`](/docs/en/settings-reference#sandbox-excludedcommands) covers when an entry applies |
| `allowUnsandboxedCommands` | `bool` | `True` | Allow the model to request running commands outside the sandbox. When `True`, the model can set `dangerouslyDisableSandbox` in tool input, which falls back to the [permissions system](#permissions-fallback-for-unsandboxed-commands) |
| `network` | [`SandboxNetworkConfig`](#sandboxnetworkconfig) | `None` | Network-specific sandbox configuration |
| `ignoreViolations` | [`SandboxIgnoreViolations`](#sandboxignoreviolations) | `None` | Configure which sandbox violations to ignore |
| `enableWeakerNestedSandbox` | `bool` | `False` | Enable a weaker nested sandbox for compatibility |

> [!NOTE]
>
> The sandbox depends on platform support. On Linux, it also needs tools like `bubblewrap` and `socat`.
>
> By default, when an enabled sandbox fails its [startup check](/docs/en/settings-reference#sandbox-failifunavailable), commands run unsandboxed with a warning on stderr. This default differs from the TypeScript SDK, where `failIfUnavailable` defaults to `true`.
>
> Set `"failIfUnavailable": True` in your sandbox settings to stop instead. `query()` then raises a [`ResultError`](#resulterror) when the sandbox fails its [startup check](/docs/en/settings-reference#sandbox-failifunavailable). Handle the error in your code:
>
> * Wrap your `async for` loop in a `try` block.
> * Read the reason in the exception's `errors` list.

To keep sandboxed commands from writing to a file, list its absolute path under [`denyWrite`](/docs/en/settings-reference#sandbox-filesystem-denywrite) in your sandbox settings, such as `"filesystem": {"denyWrite": ["/home/user/project/.env"]}`.

#### Example usage

```python theme={null}
import asyncio

from claude_agent_sdk import query, ClaudeAgentOptions

sandbox_settings = {
    "enabled": True,
    "autoAllowBashIfSandboxed": True,
    "failIfUnavailable": True,
    "network": {"allowLocalBinding": True},
}


async def main():
    try:
        async for message in query(
            prompt="Build and test my project",
            options=ClaudeAgentOptions(sandbox=sandbox_settings),
        ):
            print(message)
    except Exception as error:
        # query() raises, for example, when failIfUnavailable is set
        # and the sandbox can't start.
        print(f"Session ended with an error: {error}")


asyncio.run(main())
```

> [!WARNING]
>
> **Unix socket security**: The `allowUnixSockets` option can grant access to system services that reach outside the sandbox. For example, allowing `/var/run/docker.sock` effectively grants full host system access through the Docker API, bypassing sandbox isolation. Only allow Unix sockets that are strictly necessary and understand the security implications of each.

### `SandboxNetworkConfig`

Network-specific configuration for sandbox mode. These settings apply to sandboxed Bash commands when `enabled` is `True` in the parent [`SandboxSettings`](#sandboxsettings). They do not restrict the WebFetch tool, which uses [permission rules](/docs/en/permissions#webfetch) instead.

```python theme={null}
class SandboxNetworkConfig(TypedDict, total=False):
    allowedDomains: list[str]
    deniedDomains: list[str]
    allowManagedDomainsOnly: bool
    allowUnixSockets: list[str]
    allowAllUnixSockets: bool
    allowLocalBinding: bool
    allowMachLookup: list[str]
    httpProxyPort: int
    socksProxyPort: int
```

| Property | Type | Default | Description |
| :- | :- | :- | :- |
| `allowedDomains` | `list[str]` | `[]` | Domain names that sandboxed processes can access [without approval](/docs/en/sandbox-reference#hosts-outside-your-allowed-domains) |
| `deniedDomains` | `list[str]` | `[]` | Domain names that sandboxed processes cannot access. Takes precedence over `allowedDomains` |
| `allowManagedDomainsOnly` | `bool` | `False` | Managed-settings only: when set in managed settings, ignore `allowedDomains` and `WebFetch(domain:...)` allow rules from non-managed settings sources. Has no effect when set via SDK options |
| `allowUnixSockets` | `list[str]` | `[]` | macOS only: Unix socket paths that processes can access, such as the Docker socket |
| `allowAllUnixSockets` | `bool` | `False` | Allow access to all Unix sockets, and on Linux to VM sockets (`AF_VSOCK`) |
| `allowLocalBinding` | `bool` | `False` | On macOS, allow processes such as dev servers to listen on ports and connect to localhost |
| `allowMachLookup` | `list[str]` | `[]` | macOS only: XPC/Mach service names to allow. Supports a trailing wildcard |
| `httpProxyPort` | `int` | `None` | HTTP proxy port for network requests |
| `socksProxyPort` | `int` | `None` | SOCKS proxy port for network requests |

> [!NOTE]
>
> The built-in sandbox proxy enforces the network allowlist based on the requested hostname. By default, the proxy doesn't terminate or inspect TLS traffic, so techniques such as [domain fronting](https://en.wikipedia.org/wiki/Domain_fronting) can potentially bypass the allowlist. See [Sandboxing security limitations](/docs/en/sandbox-reference#sandbox-network-proxy) for details and [Secure deployment](/docs/en/agent-sdk/secure-deployment#traffic-forwarding) for configuring a TLS-terminating proxy.

### `SandboxIgnoreViolations`

Violations to leave out of the sandbox's violation report. Each key matches part of a command, or `*` for every command, and each value lists text to match in a violation line: `{"*": ["/etc/hosts"]}` hides violations that mention `/etc/hosts`. A matching access is still blocked. See [`sandbox.ignoreViolations`](/docs/en/settings-reference#sandbox-ignoreviolations).

```python theme={null}
SandboxIgnoreViolations = dict[str, list[str]]
```

### Permissions Fallback for Unsandboxed Commands

When the `allowUnsandboxedCommands` option is enabled, the model can request to run commands outside the sandbox by setting `dangerouslyDisableSandbox: True` in the tool input. Claude Code [evaluates permissions](/docs/en/agent-sdk/permissions#how-permissions-are-evaluated) for these requests, and some skip your `can_use_tool` handler. For example, Claude Code skips the handler when an [allow rule like `Bash(curl *)`](/docs/en/sandbox-setup#the-unsandboxed-retry-escape-hatch) approves the command.

Your `excludedCommands` entries instead take a call out of the sandbox with no model involvement; [`sandbox.excludedCommands`](/docs/en/settings-reference#sandbox-excludedcommands) covers when an entry applies.

This example's handler denies the unsandboxed Bash requests it receives unless your `is_command_authorized` function approves them:

```python theme={null}
import asyncio
from claude_agent_sdk import (
    query,
    ClaudeAgentOptions,
    PermissionResultAllow,
    PermissionResultDeny,
    ToolPermissionContext,
)


def is_command_authorized(command: str | None) -> bool:
    # Replace with your own authorization logic
    return False



async def can_use_tool(
    tool: str, input: dict, context: ToolPermissionContext
) -> PermissionResultAllow | PermissionResultDeny:
    # Check if the model is requesting to bypass the sandbox
    if tool == "Bash" and input.get("dangerouslyDisableSandbox"):
        # The model is requesting to run this command outside the sandbox
        print(f"Unsandboxed command requested: {input.get('command')}")

        if is_command_authorized(input.get("command")):
            return PermissionResultAllow()
        return PermissionResultDeny(
            message="Command not authorized for unsandboxed execution"
        )
    return PermissionResultAllow()


async def prompt_stream():
    yield {
        "type": "user",
        "message": {"role": "user", "content": "Deploy my application"},
    }


async def main():
    async for message in query(
        prompt=prompt_stream(),
        options=ClaudeAgentOptions(
            sandbox={
                "enabled": True,
                "allowUnsandboxedCommands": True,  # Model can request unsandboxed execution
            },
            permission_mode="default",
            # Before SDK 0.2.140, also register a PreToolUse hook that returns
            # {"continue_": True} to keep the input stream open for can_use_tool
            can_use_tool=can_use_tool,
        ),
    ):
        print(message)


asyncio.run(main())
```

> [!WARNING]
>
> Commands running with `dangerouslyDisableSandbox: True` have full system access. Ensure your `can_use_tool` handler validates these requests carefully.
>
> If `permission_mode` is set to `bypassPermissions` and `allowUnsandboxedCommands` is enabled, the model can autonomously execute commands outside the sandbox without approval prompts, apart from the [actions no mode auto-approves](/docs/en/permission-modes#actions-no-mode-auto-approves). This combination effectively allows the model to escape sandbox isolation silently.

## See also

* [SDK overview](/docs/en/agent-sdk/overview) - General SDK concepts
* [TypeScript SDK reference](/docs/en/agent-sdk/typescript) - TypeScript SDK documentation
* [Custom tools](/docs/en/agent-sdk/custom-tools) - Define in-process MCP tools for Claude to call
* [CLI reference](/docs/en/cli-reference) - Command-line interface
* [Common workflows](/docs/en/common-workflows) - Step-by-step guides