# Quickstart
Source: https://code.claude.com/docs/en/agent-sdk/quickstart

Get started with the Python or TypeScript Agent SDK to build AI agents that work autonomously

Use the Agent SDK to build an AI agent that reads your code, finds bugs, and fixes them, all without manual intervention.

**What you'll do:**

1. Set up a project with the Agent SDK
2. Create a file with some buggy code
3. Run an agent that finds and fixes the bugs automatically

## Prerequisites

* **Node.js 18.14+** or **Python 3.10+**
* An **Anthropic account**. If you don't have one, [sign up here](https://platform.claude.com/).

## Setup

**1. Create a project folder**

Create a new directory for this quickstart:

```bash theme={null}
mkdir my-agent
cd my-agent
```

For your own projects, you can run the SDK from any folder; it will have access to files in that directory and its subdirectories by default.

**2. Install the SDK**

Install the Agent SDK package for your language:

> [tab] TypeScript (new project)
>
> ```bash theme={null}
> npm init -y
> npm pkg set type=module
> npm install @anthropic-ai/claude-agent-sdk
> npm install --save-dev tsx
> ```
>
> Setting `"type": "module"` in `package.json` lets your agent script use top-level `await`, and [tsx](https://tsx.hirok.io) runs TypeScript files directly. npm prints `added N packages` when the install succeeds.

> [tab] TypeScript (existing project)
>
> ```bash theme={null}
> npm install @anthropic-ai/claude-agent-sdk
> npm install --save-dev tsx
> ```
>
> [tsx](https://tsx.hirok.io) runs TypeScript files directly. If your project uses CommonJS, name your agent script `agent.mts` instead of `agent.ts`. The `.mts` extension makes tsx treat the file as an ES module, so top-level `await` works without converting your whole project to ES modules. Use `agent.mts` in place of `agent.ts` in the create and run steps later in this quickstart.

> [tab] Python (uv)
>
> [Install uv](https://docs.astral.sh/uv/), a fast Python package manager that handles virtual environments automatically. Then initialize a project and add the SDK:
>
> ```bash theme={null}
> uv init
> uv add claude-agent-sdk
> ```

> [tab] Python (pip)
>
> Create and activate a virtual environment, then install the package.
>
> On macOS or Linux:
>
> ```bash theme={null}
> python3 -m venv .venv
> source .venv/bin/activate
> pip install claude-agent-sdk
> ```
>
> On Windows:
>
> ```powershell theme={null}
> py -m venv .venv
> .venv\Scripts\Activate.ps1
> pip install claude-agent-sdk
> ```
>
> If PowerShell blocks `Activate.ps1` with an execution policy error, run `Set-ExecutionPolicy -Scope Process RemoteSigned` first.

> [!NOTE]
>
> Both the TypeScript and Python SDKs bundle a native Claude Code binary, so most installs need no separate Claude Code install. Some installs have no bundled binary:
>
> * If pip installs the Python SDK's source distribution instead of a platform wheel, for example on ARM64 Windows, no binary is bundled. [Install Claude Code natively](/docs/en/setup#install-claude-code). The Python SDK finds it on your `PATH`.
> * The TypeScript SDK installs its binary through npm optional dependencies, so an install that skips them, for example `npm ci --omit=optional`, gets no binary even on a supported platform. Reinstall without skipping optional dependencies, or [install Claude Code natively](/docs/en/setup#install-claude-code) and set `pathToClaudeCodeExecutable` to its path.

**3. Set your API key**

Get an API key from the [Claude Console](https://platform.claude.com/), then set it as an environment variable in the shell where you'll run your agent:

> [tab] macOS / Linux
>
> ```bash theme={null}
> export ANTHROPIC_API_KEY=your-api-key
> ```

> [tab] Windows (PowerShell)
>
> ```powershell theme={null}
> $env:ANTHROPIC_API_KEY = "your-api-key"
> ```

The SDK reads the key from the environment of the process that runs your agent; it doesn't load `.env` files automatically. If you keep the key in a `.env` file, load it yourself, for example with the `dotenv` package, before calling the SDK.

The SDK also supports authentication via third-party API providers:

* **Amazon Bedrock**: set `CLAUDE_CODE_USE_BEDROCK=1` environment variable and configure AWS credentials
* **Claude Platform on AWS**: set `CLAUDE_CODE_USE_ANTHROPIC_AWS=1` and `ANTHROPIC_AWS_WORKSPACE_ID`, then configure AWS credentials
* **Google Cloud's Agent Platform**: set `CLAUDE_CODE_USE_VERTEX=1` environment variable and configure Google Cloud credentials
* **Microsoft Foundry**: set `CLAUDE_CODE_USE_FOUNDRY=1` environment variable and configure Azure credentials

See the setup guides for [Amazon Bedrock](/docs/en/amazon-bedrock), [Claude Platform on AWS](/docs/en/claude-platform-on-aws), [Google Cloud's Agent Platform](/docs/en/google-vertex-ai), or [Microsoft Foundry](/docs/en/microsoft-foundry) for details.

> [!NOTE]
>
> Unless previously approved, Anthropic does not allow third party developers to offer claude.ai login or rate limits for their products, including agents built on the Claude Agent SDK. Use the API key authentication methods described in this document instead.

## Create a buggy file

This quickstart walks you through building an agent that can find and fix bugs in code. First, you need a file with some intentional bugs for the agent to fix. Create `utils.py` in the `my-agent` directory and paste the following code:

```python theme={null}
def calculate_average(numbers):
    total = 0
    for num in numbers:
        total += num
    return total / len(numbers)


def get_user_name(user):
    return user["name"].upper()
```

This code has two bugs:

1. `calculate_average([])` crashes with division by zero
2. `get_user_name(None)` crashes with a TypeError

## Build an agent that finds and fixes bugs

Create `agent.py` if you're using the Python SDK, or `agent.ts` for TypeScript. Use `agent.mts` instead if your existing project uses CommonJS:

```python Python theme={null}
import asyncio
from claude_agent_sdk import query, ClaudeAgentOptions, AssistantMessage, ResultMessage


async def main():
    # Agentic loop: streams messages as Claude works
    async for message in query(
        prompt="Review utils.py for bugs that would cause crashes. Fix any issues you find.",
        options=ClaudeAgentOptions(
            allowed_tools=["Read", "Glob"],  # Auto-approve these tools
            permission_mode="acceptEdits",  # Auto-approve file edits
        ),
    ):
        # Print human-readable output
        if isinstance(message, AssistantMessage):
            for block in message.content:
                if hasattr(block, "text"):
                    print(block.text)  # Claude's reasoning
                elif hasattr(block, "name"):
                    print(f"Tool: {block.name}")  # Tool being called
        elif isinstance(message, ResultMessage):
            print(f"Done: {message.subtype}")  # Final result


asyncio.run(main())
```

```typescript TypeScript theme={null}
import { query } from "@anthropic-ai/claude-agent-sdk";

// Agentic loop: streams messages as Claude works
for await (const message of query({
  prompt: "Review utils.py for bugs that would cause crashes. Fix any issues you find.",
  options: {
    allowedTools: ["Read", "Glob"], // Auto-approve these tools
    permissionMode: "acceptEdits" // Auto-approve file edits
  }
})) {
  // Print human-readable output
  if (message.type === "assistant" && message.message?.content) {
    for (const block of message.message.content) {
      if ("text" in block) {
        console.log(block.text); // Claude's reasoning
      } else if ("name" in block) {
        console.log(`Tool: ${block.name}`); // Tool being called
      }
    }
  } else if (message.type === "result") {
    console.log(`Done: ${message.subtype}`); // Final result
  }
}
```

This code has three main parts:

1. **`query`**: the main entry point that creates the agentic loop. It returns an async iterator, so you use `async for` to stream messages as Claude works. See the full API in the [Python](/docs/en/agent-sdk/python#query) or [TypeScript](/docs/en/agent-sdk/typescript#query) SDK reference.

2. **`prompt`**: what you want Claude to do. Claude figures out which tools to use based on the task.

3. **`options`**: configuration for the agent. This example uses `allowedTools` to pre-approve `Read` and `Glob`, and `permissionMode: "acceptEdits"` to auto-approve file changes. Other options include `systemPrompt`, `mcpServers`, and more. See all options for [Python](/docs/en/agent-sdk/python#claudeagentoptions) or [TypeScript](/docs/en/agent-sdk/typescript#options).

The `async for` loop keeps running as Claude thinks, calls tools, observes results, and decides what to do next. Each iteration yields a message: Claude's reasoning, a tool call, a tool result, or the final outcome. The SDK handles the orchestration, tool execution, context management, and retries, so you consume the stream. The loop ends when Claude finishes the task or hits an error.

The message handling inside the loop filters for human-readable output. Without filtering, you'd see raw message objects including system initialization and internal state, which is useful for debugging but noisy otherwise.

> [!NOTE]
>
> This example prints Claude's text and tool calls as the loop receives them. If you don't need live output, collect the messages in the loop and read them after the loop ends. To choose between a single-shot `query()` and streaming input, see [Choose single-shot or streaming input](/docs/en/agent-sdk/streaming-vs-single-mode#choose-single-shot-or-streaming-input).

### Run your agent

Your agent is ready. Run it with the following command:

> [tab] TypeScript
>
> ```bash theme={null}
> npx tsx agent.ts
> ```
>
> If you named your script `agent.mts`, run `npx tsx agent.mts` instead.

> [tab] Python (uv)
>
> ```bash theme={null}
> uv run agent.py
> ```

> [tab] Python (pip)
>
> With your virtual environment still activated:
>
> ```bash theme={null}
> python agent.py
> ```

As it works, the agent prints its reasoning and each tool it calls, ending with `Done: success`. After running, check `utils.py`. You'll see defensive code handling empty lists and null users. Your agent autonomously:

1. **Read** `utils.py` to understand the code
2. **Analyzed** the logic and identified edge cases that would crash
3. **Edited** the file to add proper error handling

This is what makes the Agent SDK different: Claude executes tools directly instead of asking you to implement them.

> [!NOTE]
>
> If you see an authentication error such as `Not logged in` or `Invalid API key`, make sure you've set the `ANTHROPIC_API_KEY` environment variable in the shell where you run your agent. The SDK doesn't load `.env` files automatically.
>
> For the causes and fixes behind these and other authentication errors, see [Authentication errors](/docs/en/errors#authentication-errors) in the Error reference.

### Try other prompts

Now that your agent is set up, try some different prompts:

* `"Add docstrings to all functions in utils.py"`
* `"Add type hints to all functions in utils.py"`
* `"Create a README.md documenting the functions in utils.py"`

### Customize your agent

You can modify your agent's behavior by changing the options. Here are a few examples:

**Add web search capability:**

```python Python theme={null}
options = ClaudeAgentOptions(
    allowed_tools=["Read", "Glob", "WebSearch"], permission_mode="acceptEdits"
)
```

```typescript TypeScript hidelines={1,-1} theme={null}
const _ = {
  options: {
    allowedTools: ["Read", "Glob", "WebSearch"],
    permissionMode: "acceptEdits"
  }
};
```

**Give Claude a custom system prompt:**

```python Python theme={null}
options = ClaudeAgentOptions(
    allowed_tools=["Read", "Glob"],
    permission_mode="acceptEdits",
    system_prompt="You are a senior Python developer. Always follow PEP 8 style guidelines.",
)
```

```typescript TypeScript hidelines={1,-1} theme={null}
const _ = {
  options: {
    allowedTools: ["Read", "Glob"],
    permissionMode: "acceptEdits",
    systemPrompt: "You are a senior Python developer. Always follow PEP 8 style guidelines."
  }
};
```

**Run commands in the terminal:**

```python Python theme={null}
options = ClaudeAgentOptions(
    allowed_tools=["Read", "Glob", "Bash"], permission_mode="acceptEdits"
)
```

```typescript TypeScript hidelines={1,-1} theme={null}
const _ = {
  options: {
    allowedTools: ["Read", "Glob", "Bash"],
    permissionMode: "acceptEdits"
  }
};
```

With `Bash` enabled, try: `"Write unit tests for utils.py, run them, and fix any failures"`

Each of these snippets sets fields on the same options object. For more information, see [Configure your agent](/docs/en/agent-sdk/configuration).

## Key concepts

**Tools** control what your agent can do:

| Tools | What the agent can do |
| - | - |
| `Read`, `Glob`, `Grep` | Read-only analysis |
| `Read`, `Edit`, `Glob` | Analyze and modify code |
| `Read`, `Edit`, `Bash`, `Glob`, `Grep` | Full automation |

To limit the agent's built-in tools to one of these sets, pass it as `tools`. If you list a set in `allowedTools` instead, you [pre-approve those tools](/docs/en/agent-sdk/custom-tools#configure-allowed-tools), and the agent can still call the others, subject to your permission mode.

**Permission modes** control how much human oversight you want. The SDK evaluates the active mode together with your allow and deny rules in a fixed order, described in [How permissions are evaluated](/docs/en/agent-sdk/permissions#how-permissions-are-evaluated). For the full list of modes, their behavior, and when to use each, see [Permission mode in How the agent loop works](/docs/en/agent-sdk/agent-loop#permission-mode).

## Next steps

Now that you've created your first agent, learn how to extend its capabilities and tailor it to your use case:

* **[Configure your agent](/docs/en/agent-sdk/configuration)**: compose the options object and find the page that covers each setting
* **[Permissions](/docs/en/agent-sdk/permissions)**: control what your agent can do and when it needs approval
* **[Hooks](/docs/en/agent-sdk/hooks)**: run custom code before or after tool calls
* **[Sessions](/docs/en/agent-sdk/sessions)**: build multi-turn agents that maintain context
* **[MCP servers](/docs/en/agent-sdk/mcp)**: connect to databases, browsers, APIs, and other external systems
* **[Hosting](/docs/en/agent-sdk/hosting)**: deploy agents to Docker, cloud, and CI/CD
* **[Example agents](https://github.com/anthropics/claude-agent-sdk-demos)**: see complete examples: email assistant, research agent, and more
* **[Troubleshooting](/docs/en/agent-sdk/troubleshooting)**: fix errors when the CLI fails to start or exits, or a result arrives without structured output