# Securely deploying AI agents
Source: https://code.claude.com/docs/en/agent-sdk/secure-deployment

A guide to securing Claude Code and Agent SDK deployments with isolation, credential management, and network controls

Claude Code and the Agent SDK can execute code, access files, and interact with external services on your behalf.

Unlike traditional software that follows predetermined code paths, these tools generate their actions dynamically based on context and goals. This flexibility is what makes them useful, but it also means their behavior can be influenced by the content they process: files, webpages, or user input. This is sometimes called prompt injection. For example, if a repository's README contains unusual instructions, Claude Code might incorporate those into its actions in ways the operator didn't anticipate. This guide covers practical ways to reduce this risk.

Not every deployment needs maximum security. A developer running Claude Code on their laptop has different requirements than a company processing customer data in a multi-tenant environment. This guide presents options ranging from Claude Code's built-in security features to hardened production architectures, so you can choose what fits your situation.

## Threat model

Agents can take unintended actions due to prompt injection (instructions embedded in content they process) or model error. Claude models are designed to resist this; see the [model overview](https://platform.claude.com/docs/en/about-claude/models/overview) and the system card for the model you deploy for evaluation details.

Defense in depth is still good practice.

## Built-in security features

Claude Code includes several security features that address common concerns. See the [security documentation](/docs/en/security) for full details.

* **Permissions system**: Permission rules decide whether a tool call runs, is blocked, or asks for approval first. For the forms a Bash rule misses and how rules combine with permission modes, see [What a Bash rule doesn't match](/docs/en/permissions#bash-rule-limits) and [Configure permissions](/docs/en/agent-sdk/permissions). Administrators can also set rules in [managed settings](/docs/en/permissions#managed-settings).
* **Critical-path removals**: With the permission mode set to `default`, an `rm` or `rmdir` command recognized as removing your working directory or another [critical path](/docs/en/permission-modes#critical-paths) needs approval. A matching allow rule doesn't skip that approval. This is a permission gate, not a sandbox. To control what the agent can write, use [filesystem controls](#filesystem-configuration).
  * Under the sandbox's [auto-allow mode](/docs/en/sandbox-setup#auto-allow-mode), some critical-path removals in [inline scripts](/docs/en/permission-modes#removals-inside-nested-commands-and-inline-scripts) run without that approval.
* **Web search summarization**: Search results are summarized rather than passing raw content directly into the context, reducing the risk of prompt injection from malicious web content.
* **Sandbox mode**: Bash commands can run in a sandboxed environment that restricts filesystem and network access. See the [sandboxing documentation](/docs/en/sandboxing) for details.

## Working directories you don't trust

When your application passes a directory in the `cwd` option, such as a repository a user picked or cloned, the session loads project configuration from that directory with no [trust dialog](/docs/en/permissions#what-runs-before-you-trust-a-folder).

> [!WARNING]
>
> If you omit the `settingSources` option or include `"project"` or `"local"` in it, a session can run commands from the working directory when it starts:
>
> * `"project"`: the session loads `.claude/settings.json`, runs its [`SessionStart` hooks](/docs/en/hooks#sessionstart), and can start the MCP servers in [`.mcp.json`](/docs/en/agent-sdk/mcp#add-a-server-from-a-config-file)
> * `"local"`: the session loads `.claude/settings.local.json` and runs its `SessionStart` hooks

To skip the directory's settings, hooks, and `.mcp.json` servers, pass [`settingSources: ["user"]`](/docs/en/agent-sdk/claude-code-features#control-filesystem-settings-with-settingsources), or `setting_sources=["user"]` in Python. User-level hooks and MCP servers of the account that runs the process still run in the working directory. A user-level hook whose command is a relative path, such as `./check.sh`, runs the directory's `check.sh`.

This example sets the `settingSources` option to `["user"]` for a session in the directory the user picked:

```typescript TypeScript theme={null}
import { query } from "@anthropic-ai/claude-agent-sdk";

for await (const message of query({
  prompt: "What files are here?",
  options: {
    cwd: "/path/to/untrusted-project",
    // Skip the directory's settings, hooks, and .mcp.json servers
    settingSources: ["user"],
  },
})) {
  console.log(message);
}
```

```python Python theme={null}
import asyncio

from claude_agent_sdk import ClaudeAgentOptions, query


async def main():
    async for message in query(
        prompt="What files are here?",
        options=ClaudeAgentOptions(
            cwd="/path/to/untrusted-project",
            # Skip the directory's settings, hooks, and .mcp.json servers
            setting_sources=["user"],
        ),
    ):
        print(message)


asyncio.run(main())
```

To confirm that the session skips the directory's hooks, point the `cwd` option at a test directory whose `.claude/settings.json` has a `SessionStart` hook that writes a file, then run the example. The file doesn't appear. If you remove the `settingSources` option and run the example again, the file appears.

To also skip the account's user-level hooks and MCP servers, pass `settingSources: []`. If you use the Python SDK, check [Settings sources default](/docs/en/agent-sdk/migration-guide#settings-sources-default) for the release from which an empty list takes effect. For inputs that still load, such as managed policy settings, see [What settingSources does not control](/docs/en/agent-sdk/claude-code-features#what-settingsources-does-not-control).

> [!NOTE]
>
> If you set the `settingSources` option to `["user"]` or `[]`, Claude can still act in the directory, read its files, and be influenced by what they say. When a directory's contents are untrusted, also apply [isolation technologies](#isolation-technologies).

## Security principles

For deployments that require additional hardening beyond Claude Code's defaults, these principles guide the available options.

### Security boundaries

A security boundary separates components with different trust levels. For high-security deployments, you can place sensitive resources (like credentials) outside the boundary containing the agent. If something goes wrong in the agent's environment, resources outside that boundary remain protected.

For example, rather than giving an agent direct access to an API key, you could run a proxy outside the agent's environment that injects the key into requests. The agent can make API calls, but it never sees the credential itself. This pattern is useful for multi-tenant deployments or when processing untrusted content.

### Least privilege

When needed, you can restrict the agent to only the capabilities required for its specific task:

| Resource | Restriction options |
| - | - |
| Filesystem | Mount only needed directories, prefer read-only |
| Network | Restrict to specific endpoints via proxy |
| Credentials | Inject via proxy rather than exposing directly |
| System capabilities | Drop Linux capabilities in containers |

### Defense in depth

For high-security environments, layering multiple controls provides additional protection. Options include:

* Container isolation
* Network restrictions
* Filesystem controls
* Request validation at a proxy

The right combination depends on your threat model and operational requirements.

## Isolation technologies

Different isolation technologies offer different tradeoffs between security strength, performance, and operational complexity.

> [!NOTE]
>
> In all of these configurations, Claude Code (or your Agent SDK application) runs inside the isolation boundary (the sandbox, container, or VM). The security controls described below restrict what the agent can access from within that boundary.

| Technology | Isolation strength | Performance overhead | Complexity |
| - | - | - | - |
| Sandbox runtime | Good (secure defaults) | Very low | Low |
| Containers (Docker) | Setup dependent | Low | Medium |
| gVisor | Excellent (with correct setup) | Medium/High | Medium |
| VMs (Firecracker, QEMU) | Excellent (with correct setup) | High | Medium/High |

### Sandbox runtime

For lightweight isolation without containers, [sandbox-runtime](https://github.com/anthropics/sandbox-runtime) enforces filesystem and network restrictions at the OS level.

The main advantage is simplicity: no Docker configuration, container images, or networking setup required. The proxy and filesystem restrictions are built in.

**How it works:**

* **Filesystem**: Uses OS primitives (`bubblewrap` on Linux, `sandbox-exec` on macOS) to apply your write allowlist and read deny list by path
* **Network**: Runs commands in their own network namespace (Linux) or under a Seatbelt profile (macOS) and routes their traffic through a built-in proxy that allows the configured domains. A connection to an outside host that skips the proxy fails.
* **Configuration**: JSON-based lists of domains and filesystem paths

**Setup:**

For the install, configuration, and launch steps, see [Set up and launch the runtime](/docs/en/sandbox-environments#set-up-and-launch-the-runtime).

**Security considerations:**

1. **Same-host kernel**: Unlike VMs, sandboxed processes share the host kernel. A kernel vulnerability could theoretically enable escape. For some threat models this is acceptable, but if you need kernel-level isolation, use gVisor or a separate VM.

2. **No TLS inspection**: By default, the proxy enforces the allowlist based on the client-supplied hostname and doesn't terminate or inspect encrypted traffic. Code running inside the sandbox can potentially use [domain fronting](https://en.wikipedia.org/wiki/Domain_fronting) or similar techniques to reach hosts outside the allowlist. If your threat model requires stronger guarantees, use a TLS-terminating proxy that inspects traffic, as [Traffic forwarding](#traffic-forwarding) describes. For more information, see the [sandboxing security limitations](/docs/en/sandbox-reference#sandbox-network-proxy).

3. **Credentials for allowed domains**: If the agent has permissive credentials for an allowed domain, ensure it cannot use that domain to trigger other network requests or to exfiltrate data.

For many single-developer and CI/CD use cases, sandbox-runtime raises the bar significantly with minimal setup. The sections below cover containers and VMs for deployments requiring stronger isolation.

### Containers

Containers provide isolation through Linux namespaces. Each container has its own view of the filesystem, process tree, and network stack, while sharing the host kernel.

A security-hardened container configuration might look like this:

```bash theme={null}
docker run \
  --cap-drop ALL \
  --security-opt no-new-privileges \
  --security-opt seccomp=/path/to/seccomp-profile.json \
  --read-only \
  --tmpfs /tmp:rw,noexec,nosuid,size=100m \
  --tmpfs /home/agent:rw,noexec,nosuid,size=500m \
  --network none \
  --memory 2g \
  --cpus 2 \
  --pids-limit 600 \
  --init \
  --user 1000:1000 \
  -v /path/to/code:/workspace:ro \
  -v /var/run/proxy.sock:/var/run/proxy.sock:ro \
  agent-image
```

Here's what each option does:

| Option | Purpose |
| - | - |
| `--cap-drop ALL` | Removes Linux capabilities like `NET_ADMIN` and `SYS_ADMIN` that could enable privilege escalation |
| `--security-opt no-new-privileges` | Prevents processes from gaining privileges through setuid binaries |
| `--security-opt seccomp=...` | Restricts available syscalls; Docker's default blocks \~44, custom profiles can block more |
| `--read-only` | Makes the container's root filesystem immutable, preventing the agent from persisting changes |
| `--tmpfs /tmp:...` | Provides a writable temporary directory that's cleared when the container stops |
| `--network none` | Cuts the container off from external networks |
| `--memory 2g` | Limits memory usage to prevent resource exhaustion |
| `--pids-limit 600` | Limits processes and threads to prevent fork bombs |
| `--init` | Reaps zombie processes, which can otherwise exhaust the process limit and cause the agent's shell commands to fail |
| `--user 1000:1000` | Runs as a non-root user |
| `-v ...:/workspace:ro` | Mounts code read-only so the agent can analyze but not modify it. **Avoid mounting sensitive host directories like `~/.ssh`, `~/.aws`, or `~/.config`** |
| `-v .../proxy.sock:...` | Mounts a Unix socket connected to a proxy running outside the container (see below) |

**Unix socket architecture:**

With `--network none`, a DNS lookup or a direct connection to another host fails inside the container. To let code in the container reach other hosts, run a proxy on the host and mount its Unix socket into the container. If you point `ANTHROPIC_BASE_URL` or `HTTP_PROXY` at a port on `localhost`, as [Configuring Claude Code to use a proxy](#configuring-claude-code-to-use-a-proxy) shows, relay that port inside the container to the socket.

You can set up this proxy to enforce domain allowlists, inject credentials, and log all traffic.

> [!WARNING]
>
> Within your proxy's allowlist, the agent can send data to any allowed domain. Allow only the domains the agent needs.

**Additional hardening options:**

| Option | Purpose |
| - | - |
| `--userns-remap` | Maps container root to unprivileged host user; requires daemon configuration but limits damage from container escape |
| `--ipc private` | Isolates inter-process communication to prevent cross-container attacks |

### gVisor

Standard containers share the host kernel: when code inside a container makes a system call, it goes directly to the same kernel that runs the host. This means a kernel vulnerability could allow container escape. gVisor addresses this by intercepting system calls in userspace before they reach the host kernel, implementing its own compatibility layer that handles most syscalls without involving the real kernel.

If an agent runs malicious code (perhaps due to prompt injection), that code runs in the container and could attempt kernel exploits. With gVisor, the attack surface is much smaller: the malicious code would need to exploit gVisor's userspace implementation first and would have limited access to the real kernel.

To use gVisor with Docker, install the `runsc` runtime and configure the daemon:

```json /etc/docker/daemon.json theme={null}
{
  "runtimes": {
    "runsc": {
      "path": "/usr/local/bin/runsc"
    }
  }
}
```

Then run containers with:

```bash theme={null}
docker run --runtime=runsc agent-image
```

**Performance considerations:**

| Workload | Overhead |
| - | - |
| CPU-bound computation | \~0% (no syscall interception) |
| Simple syscalls | \~2× slower |
| File I/O intensive | Up to 10-200× slower for heavy open/close patterns |

For multi-tenant environments or when processing untrusted content, the additional isolation is often worth the overhead.

### Virtual machines

VMs provide hardware-level isolation through CPU virtualization extensions. Each VM runs its own kernel, creating a strong boundary. A vulnerability in the guest kernel doesn't directly compromise the host. However, VMs aren't automatically "more secure" than alternatives like gVisor. VM security depends heavily on the hypervisor and device emulation code.

Firecracker is designed for lightweight microVM isolation. It can boot VMs in under 125ms with less than 5 MiB memory overhead, stripping away unnecessary device emulation to reduce attack surface.

With this approach, the agent VM has no external network interface. Instead, it communicates through `vsock` (virtual sockets). All traffic routes through vsock to a proxy on the host, which enforces allowlists and injects credentials before forwarding requests.

### Cloud deployments

For cloud deployments, you can combine any of the above isolation technologies with cloud-native network controls:

1. Run agent containers in a private subnet with no internet gateway
2. Configure cloud firewall rules (AWS Security Groups, GCP VPC firewall) to block all egress except to your proxy
3. Run a proxy (such as [Envoy](https://www.envoyproxy.io/) with its `credential_injector` filter) that validates requests, enforces domain allowlists, injects credentials, and forwards to external APIs
4. Assign minimal IAM permissions to the agent's service account, routing sensitive access through the proxy where possible
5. Log all traffic at the proxy for audit purposes

## Credential management

Agents often need credentials to call APIs, access repositories, or interact with cloud services. The challenge is providing this access without exposing the credentials themselves.

### The proxy pattern

The recommended approach is to run a proxy outside the agent's security boundary that injects credentials into outgoing requests. The agent sends requests without credentials, the proxy adds them, and forwards the request to its destination.

This pattern has several benefits:

1. The agent never sees the actual credentials
2. The proxy can enforce an allowlist of permitted endpoints
3. The proxy can log all requests for auditing
4. Credentials are stored in one secure location rather than distributed to each agent

### Configuring Claude Code to use a proxy

Claude Code supports two methods for routing sampling requests through a proxy:

**Option 1: ANTHROPIC_BASE_URL (simple but only for sampling API requests)**

```bash theme={null}
export ANTHROPIC_BASE_URL="http://localhost:8080"
```

This tells Claude Code and the Agent SDK to send sampling requests to your proxy instead of the Claude API directly. Your proxy receives plaintext HTTP requests, can inspect and modify them (including injecting credentials), then forwards to the real API.

**Option 2: HTTP_PROXY / HTTPS_PROXY (system-wide)**

```bash theme={null}
export HTTP_PROXY="http://localhost:8080"
export HTTPS_PROXY="http://localhost:8080"
```

Claude Code and the Agent SDK then route HTTP traffic through the proxy. For HTTPS, the proxy creates an encrypted CONNECT tunnel: it cannot see or modify request contents without TLS interception.

### Implementing a proxy

You can build your own proxy or use an existing one:

* [Envoy Proxy](https://www.envoyproxy.io/): production-grade proxy with `credential_injector` filter for adding auth headers
* [mitmproxy](https://mitmproxy.org/): TLS-terminating proxy for inspecting and modifying HTTPS traffic
* [Squid](http://www.squid-cache.org/): caching proxy with access control lists
* [LiteLLM](https://github.com/BerriAI/litellm): LLM gateway with credential injection and rate limiting

### Credentials for other services

Beyond sampling from the Claude API, agents often need authenticated access to other services, such as git repositories, databases, and internal APIs. There are two main approaches:

#### Custom tools

Provide access through an MCP server or custom tool that routes requests to a service running outside the agent's security boundary. The agent calls the tool, but the actual authenticated request happens outside. The tool calls to a proxy which injects the credentials.

For example, a git MCP server could accept commands from the agent but forward them to a git proxy running on the host, which adds authentication before contacting the remote repository. The agent never sees the credentials.

Advantages:

* **No TLS interception**: The external service makes authenticated requests directly
* **Credentials stay outside**: The agent only sees the tool interface, not the underlying credentials

#### Traffic forwarding

For Claude API calls, `ANTHROPIC_BASE_URL` lets you route requests to a proxy that can inspect and modify them in plaintext. But for other HTTPS services (GitHub, npm registries, internal APIs), the traffic is often encrypted end-to-end. Even if you route it through a proxy via `HTTP_PROXY`, the proxy only sees an opaque TLS tunnel and can't inject credentials.

To modify HTTPS traffic to arbitrary services, without using a custom tool, you need a TLS-terminating proxy that decrypts traffic, inspects or modifies it, then re-encrypts it before forwarding. This requires:

1. Running the proxy outside the agent's container
2. Installing the proxy's CA certificate in the agent's trust store (so the agent trusts the proxy's certificates)
3. Configuring `HTTP_PROXY`/`HTTPS_PROXY` to route traffic through the proxy

This approach handles any HTTP-based service without writing custom tools, but adds complexity around certificate management.

Note that not all programs respect `HTTP_PROXY`/`HTTPS_PROXY`. Most tools (curl, pip, npm, git) do, but some may bypass these variables and connect directly. For example, Node.js `fetch()` ignores these variables by default; in Node 24+ you can set `NODE_USE_ENV_PROXY=1` to enable support. To cover tools that ignore these variables, you can use [proxychains](https://github.com/haad/proxychains) to intercept network calls, or configure iptables to redirect outbound traffic to a transparent proxy.

> [!NOTE]
>
> A **transparent proxy** intercepts traffic at the network level, so the client doesn't need to be configured to use it. Regular proxies require clients to explicitly connect and speak HTTP CONNECT or SOCKS. Transparent proxies (like Squid or mitmproxy in transparent mode) can handle raw redirected TCP connections.

Both approaches still require the TLS-terminating proxy and trusted CA certificate. They just ensure traffic actually reaches the proxy.

## Filesystem configuration

Filesystem controls determine what files the agent can read and write.

### Read-only code mounting

When the agent needs to analyze code but not modify it, mount the directory read-only:

```bash theme={null}
docker run -v /path/to/code:/workspace:ro agent-image
```

> [!WARNING]
>
> Even read-only access to a code directory can expose credentials. Common files to exclude or sanitize before mounting:
>
> | File | Risk |
> | - | - |
> | `.env`, `.env.local` | API keys, database passwords, secrets |
> | `~/.git-credentials` | Git passwords/tokens in plaintext |
> | `~/.aws/credentials` | AWS access keys |
> | `~/.config/gcloud/application_default_credentials.json` | Google Cloud ADC tokens |
> | `~/.azure/` | Azure CLI credentials |
> | `~/.docker/config.json` | Docker registry auth tokens |
> | `~/.kube/config` | Kubernetes cluster credentials |
> | `.npmrc`, `.pypirc` | Package registry tokens |
> | `*-service-account.json` | GCP service account keys |
> | `*.pem`, `*.key` | Private keys |
>
> Consider copying only the source files needed, or using `.dockerignore`-style filtering.

### Writable locations

If the agent needs to write files, you have a few options depending on whether you want changes to persist:

For ephemeral workspaces in containers, use `tmpfs` mounts that exist only in memory and are cleared when the container stops:

```bash theme={null}
docker run \
  --read-only \
  --tmpfs /tmp:rw,noexec,nosuid,size=100m \
  --tmpfs /workspace:rw,noexec,size=500m \
  agent-image
```

If you want to review changes before persisting them, an overlay filesystem lets the agent write without modifying underlying files. Changes are stored in a separate layer you can inspect, apply, or discard. For fully persistent output, mount a dedicated volume but keep it separate from sensitive directories.

## Further reading

* [Claude Code security documentation](/docs/en/security)
* [Hosting the Agent SDK](/docs/en/agent-sdk/hosting)
* [Handling permissions](/docs/en/agent-sdk/permissions)
* [Sandbox runtime](https://github.com/anthropics/sandbox-runtime)
* [The Lethal Trifecta for AI Agents](https://simonwillison.net/2025/Jun/16/the-lethal-trifecta/)
* [OWASP Top 10 for LLM Applications](https://owasp.org/www-project-top-10-for-large-language-model-applications/)
* [Docker Security Best Practices](https://docs.docker.com/engine/security/)
* [gVisor Documentation](https://gvisor.dev/docs/)
* [Firecracker Documentation](https://firecracker-microvm.github.io/)