# Persist sessions to external storage
Source: https://code.claude.com/docs/en/agent-sdk/session-storage

Mirror Agent SDK session transcripts to your own object store, key-value store, or database so other hosts can resume your sessions.

By default, the SDK writes session transcripts to JSONL files under `~/.claude/projects/` on the local filesystem. A `SessionStore` adapter lets you mirror those transcripts to your own backend, such as an object store, a key-value store, or a database, so a session created on one host can be resumed on another host running from a matching working directory.

Common reasons to use a session store:

* **Multi-host deployments.** Serverless functions, autoscaled workers, and CI runners don't share a filesystem. A shared store lets replicas resume each other's sessions.
* **Durability.** Local containers are ephemeral. An external store survives restarts and redeploys.
* **Compliance and audit.** Keep transcripts in storage you already govern, with your own retention rules, encryption, and access controls.

## The `SessionStore` interface

A `SessionStore` is an object with two required methods, `append` and `load`, and four optional methods. The SDK calls `append` to write transcript entries during a query and `load` to read them back for resume.

```typescript TypeScript theme={null}
// Exported from @anthropic-ai/claude-agent-sdk as
// SessionStore, SessionKey, SessionStoreEntry, SessionSummaryEntry.

type SessionKey = {
  projectKey: string;
  sessionId: string;
  subpath?: string;
};

type SessionStore = {
  // Required
  append(key: SessionKey, entries: SessionStoreEntry[]): Promise<void>;
  load(key: SessionKey): Promise<SessionStoreEntry[] | null>;

  // Optional
  listSessions?(
    projectKey: string,
  ): Promise<Array<{ sessionId: string; mtime: number }>>;
  listSessionSummaries?(projectKey: string): Promise<SessionSummaryEntry[]>;
  delete?(key: SessionKey): Promise<void>;
  listSubkeys?(key: {
    projectKey: string;
    sessionId: string;
  }): Promise<string[]>;
};

type SessionSummaryEntry = {
  sessionId: string;
  mtime: number;
  data: Record<string, unknown>;
};
```

```python Python theme={null}
# Exported from claude_agent_sdk as
# SessionStore, SessionKey, SessionStoreEntry, SessionSummaryEntry.

class SessionKey(TypedDict):
    project_key: str
    session_id: str
    subpath: NotRequired[str]

class SessionStore(Protocol):
    # Required
    async def append(
        self, key: SessionKey, entries: list[SessionStoreEntry]
    ) -> None: ...
    async def load(self, key: SessionKey) -> list[SessionStoreEntry] | None: ...

    # Optional — omit or raise NotImplementedError
    async def list_sessions(
        self, project_key: str
    ) -> list[SessionStoreListEntry]: ...
    async def list_session_summaries(
        self, project_key: str
    ) -> list[SessionSummaryEntry]: ...
    async def delete(self, key: SessionKey) -> None: ...
    async def list_subkeys(self, key: SessionListSubkeysKey) -> list[str]: ...

class SessionSummaryEntry(TypedDict):
    session_id: str
    mtime: int
    data: dict[str, Any]
```

`SessionKey` addresses one transcript. `projectKey` is a stable, filesystem-safe encoding of the working directory, `sessionId` is the session UUID, and `subpath` is set when the entry belongs to a subagent transcript or sidecar file rather than the main conversation.

Because `projectKey` encodes the working directory, resume or continue from the store from a working directory matching the original run's. In TypeScript, if you set [`CLAUDE_CODE_PROJECT_DIR_NAME`](/docs/en/sessions#name-the-project-directory-yourself) beside `CLAUDE_CONFIG_DIR` in a query's [`env` option](/docs/en/agent-sdk/typescript#options), the SDK keys that query's entries, and its `resume` and `continue` lookups, by that name instead. Because standalone helpers such as `listSessions` and `deleteSession` take no `env` and read the process environment, set `CLAUDE_CONFIG_DIR` and the same name in the host process environment too. Requires Agent SDK v0.3.234 or later.

Treat `subpath` as an opaque key suffix; it follows the on-disk layout, for example `subagents/agent-<id>`. When `subpath` is undefined the key refers to the main transcript.

| Method | Required | Called when |
| :- | :- | :- |
| `append` | Yes | While a query runs, with batches of transcript entries. Entries are JSON-safe objects, one per line in the local JSONL. |
| `load` | Yes | Before the subprocess spawns when `resume` is set or `continue: true` resolves the newest store session, and once per session when listing falls back from `listSessionSummaries`. Return `null` if the session is unknown. |
| `listSessions` | No | By `listSessions({ sessionStore })` and by `query()`/`startup()` with `continue: true`. If undefined, `continue: true` throws, and `listSessions({ sessionStore })` throws unless `listSessionSummaries` is implemented. |
| `listSessionSummaries` | No | By `listSessions({ sessionStore })` to read metadata for all sessions in one call. Maintain the summaries inside `append`. If undefined, listing falls back to `listSessions` plus a per-session `load`. |
| `delete` | No | By `deleteSession({ sessionStore })`. Deleting the main key (no `subpath`) must cascade to all subkeys for that session and also remove the session's summary entry, so a deleted session stops appearing in `listSessionSummaries`. If undefined, deletion is a no-op, which suits append-only backends. |
| `listSubkeys` | No | During resume, to discover subagent transcripts. If undefined, only the main transcript is restored. |

In a `SessionSummaryEntry`, `mtime` is the sidecar's storage write time and must share a clock source with the `mtime` values `listSessions` returns. `data` is opaque SDK-owned state; persist it verbatim without interpreting it.

Build the entries by calling the exported `foldSessionSummary` helper, `fold_session_summary` in Python, on each batch inside `append`. Skip batches whose key has a `subpath`; subagent transcripts must not contribute to the main session's summary. The fold never sets `mtime`: stamp it at persist time, through the `options.mtime` argument in TypeScript or by overwriting the field on the returned entry in Python. Concurrent `append` calls for the same session can race on the sidecar, so serialize the read-fold-write with a transaction, a compare-and-swap, or a per-session lock; the fold itself is pure.

For what the SDK does with the transcript `load` returns, see [Resume from the store](#resume-from-the-store).

## Quick start

The SDK ships an `InMemorySessionStore` for development and testing. The example below runs a query with the store attached, captures the session ID from the result message, then resumes from the store in a second `query()` call. The second call passes the same store instance plus `resume`, so the SDK loads the transcript from the store instead of the local filesystem:

```typescript TypeScript theme={null}
import { query, InMemorySessionStore } from "@anthropic-ai/claude-agent-sdk";

const store = new InMemorySessionStore();

let sessionId: string | undefined;
try {
  for await (const message of query({
    prompt: "List the TypeScript files under src/",
    options: { sessionStore: store },
  })) {
    if (message.type === "result") {
      sessionId = message.session_id;
    }
  }
} catch (error) {
  // A single-shot query() throws after yielding an error result. If the
  // failure was an error result, sessionId was already captured by the loop
  // above; connection or process failures yield no result message.
  console.error(`Session ended with an error: ${error}`);
}

// Resume from the store. The agent has full context from the first call.
for await (const message of query({
  prompt: "Summarize what those files do",
  options: { sessionStore: store, resume: sessionId },
})) {
  if (message.type === "result" && message.subtype === "success") {
    console.log(message.result);
  }
}
```

```python Python theme={null}
import asyncio
from claude_agent_sdk import (
    ClaudeAgentOptions,
    InMemorySessionStore,
    ResultMessage,
    query,
)

store = InMemorySessionStore()


async def main():
    session_id = None
    try:
        async for message in query(
            prompt="List the Python files under src/",
            options=ClaudeAgentOptions(session_store=store),
        ):
            if isinstance(message, ResultMessage):
                session_id = message.session_id
    except Exception as error:
        # A single-shot query() raises after yielding an error result. If the
        # failure was an error result, session_id was already captured by the
        # loop above; connection or process failures yield no result message.
        print(f"Session ended with an error: {error}")

    # Resume from the store. The agent has full context from the first call.
    async for message in query(
        prompt="Summarize what those files do",
        options=ClaudeAgentOptions(session_store=store, resume=session_id),
    ):
        if isinstance(message, ResultMessage) and message.subtype == "success":
            print(message.result)


asyncio.run(main())
```

The second query prints a summary of the files from the first query, which shows the agent resumed with full context from the store.

## Write your own adapter

Implement `append` and `load` against your backend. Add `listSessions`, `listSessionSummaries`, `delete`, and `listSubkeys` if you want `listSessions()`, one-call metadata reads, `deleteSession()`, and subagent resume to work against the store.

Entries passed to `append` are typed as `SessionStoreEntry` (a `{ type: string; ... }` object). Treat them as opaque JSON-safe values: persist them in order and return them from `load` in the same order. Each entry you return must be deep-equal to the one that was appended.

## Reference implementations

Both SDK repositories include runnable reference adapters under [`examples/session-stores/`](https://github.com/anthropics/claude-agent-sdk-typescript/tree/main/examples/session-stores) in TypeScript and [`examples/session_stores/`](https://github.com/anthropics/claude-agent-sdk-python/tree/main/examples/session_stores) in Python. There is one adapter per storage type, and each shows how `append` and `load` map onto that kind of backend. They are not published as packages; copy the adapter for the type closest to your backend into your project, install your backend's client, and adapt it.

| Storage type | Storage model | Example adapter |
| :- | :- | :- |
| Object store | One part file per `append()`; `load()` lists the parts, sorts them, and concatenates. | S3 ([TypeScript](https://github.com/anthropics/claude-agent-sdk-typescript/tree/main/examples/session-stores/s3), [Python](https://github.com/anthropics/claude-agent-sdk-python/blob/main/examples/session_stores/s3_session_store.py)) |
| Key-value store | One list per transcript that `append()` pushes to and `load()` reads in range, plus a sorted index of sessions. | Redis ([TypeScript](https://github.com/anthropics/claude-agent-sdk-typescript/tree/main/examples/session-stores/redis), [Python](https://github.com/anthropics/claude-agent-sdk-python/blob/main/examples/session_stores/redis_session_store.py)) |
| Relational database or document store | One row or document per entry, stored as JSON and ordered by a key assigned on insert. | Postgres ([TypeScript](https://github.com/anthropics/claude-agent-sdk-typescript/tree/main/examples/session-stores/postgres), [Python](https://github.com/anthropics/claude-agent-sdk-python/blob/main/examples/session_stores/postgres_session_store.py)) |

Each adapter takes a pre-configured client instance, so you control credentials, TLS, region, and pooling. The following example wires the object-store adapter into `query()` and then resumes from it on another host:

```typescript TypeScript theme={null}
import { query } from "@anthropic-ai/claude-agent-sdk";
import { S3Client } from "@aws-sdk/client-s3";
import { S3SessionStore } from "./S3SessionStore"; // copied from examples/session-stores/s3

const bucket = process.env.TRANSCRIPT_BUCKET;
if (!bucket) {
  throw new Error(
    "Set the TRANSCRIPT_BUCKET environment variable to the name of an S3 bucket your AWS account owns"
  );
}

const store = new S3SessionStore({
  bucket,
  prefix: "transcripts",
  client: new S3Client({ region: "us-east-1" }),
});

for await (const message of query({
  prompt: "Hello!",
  options: { sessionStore: store },
})) {
  if (message.type === "result" && message.subtype === "success") {
    console.log(message.result);
  }
}

// Later, possibly on a different host:
for await (const message of query({
  prompt: "Continue where we left off",
  options: { sessionStore: store, resume: "previous-session-id" },
})) {
  // ...
}
```

### Validate your adapter

Both SDKs ship a conformance suite that asserts the behavioral contract `append`, `load`, and the optional methods must satisfy. Tests for optional methods skip automatically when those methods are not implemented.

To run the TypeScript suite, import the `runSessionStoreConformance` function from `@anthropic-ai/claude-agent-sdk/testing`. Call it in a test file as `runSessionStoreConformance(() => new MyStore(), { test })`. The first argument returns an empty store, and the `test` function comes from your test runner. Requires Agent SDK v0.3.345 or later.

To run the Python suite with pytest, install pytest first:

```bash theme={null}
pip install pytest
```

Then pass your adapter to the suite in a test file as a zero-argument factory, which `run_session_store_conformance` calls once per contract to build a fresh store:

```python Python theme={null}
import pytest
from claude_agent_sdk.testing import run_session_store_conformance


@pytest.mark.anyio
async def test_my_store_conformance():
    await run_session_store_conformance(MyRedisStore)
```

Passing the `MyRedisStore` class itself, as this example does, works when the constructor takes no arguments. For an adapter that takes a pre-configured client, pass a lambda that constructs the store instead. Because the contracts reuse the same session keys, each store the factory returns must start with empty storage, so have the lambda provision isolated backing storage per call, such as a fresh in-memory fake, a unique key prefix, or a new test database.

## Behavior notes

### Dual-write architecture

The Claude Code subprocess writes transcript entries to local disk first, and the SDK then forwards them to your store's `append()`. Which copy outlives the run depends on how the run started:

* **Fresh session, or a resume when the store has nothing for the session**: the local transcript under your config directory outlives the run, and the store receives a copy.
* **Run [resumed from the store](#resume-from-the-store)**: the local copy is deleted at run end, so the store holds the only durable copy.

If you don't want a fresh session to leave a transcript on local disk, set `CLAUDE_CONFIG_DIR` to a new, private temp directory in `options.env`. A run resumed from the store already deletes its local copy, so it needs no such setting. In TypeScript, spread `process.env` into `env` as well, since the [`env` option](/docs/en/agent-sdk/typescript#options) replaces the subprocess environment.

If you set `CLAUDE_CONFIG_DIR` to a temp directory and sign in with a [claude.ai login](/docs/en/authentication#credential-management) or an [`apiKeyHelper`](/docs/en/settings-reference#apikeyhelper) in your user `settings.json`, the run fails with `Not logged in`. To authenticate the run, set a long-lived token, set an API key, or copy your config files:

* **Long-lived token**: if you run the agent yourself under your own Claude subscription, set `CLAUDE_CODE_OAUTH_TOKEN` in `env` to a token from [`claude setup-token`](/docs/en/authentication#generate-a-long-lived-token).
* **API key**: set `ANTHROPIC_API_KEY` in `env`.
* **Config files**: if you sign in through files in your usual config directory, such as OAuth credentials or an `apiKeyHelper` in your user `settings.json`, copy them into the temp directory.

Two options conflict with the mirror, and the SDK throws at startup if you combine either with a store:

* **`persistSession: false`** in TypeScript: turns off the local writes the mirror is built from. The Python SDK has no equivalent option.
* **File checkpointing**, `enableFileCheckpointing` in TypeScript or `enable_file_checkpointing` in Python: writes its file backups straight to local disk, and the SDK doesn't mirror them to the store.

### Resume from the store

When you pass `resume`, or `continue: true` in TypeScript or `continue_conversation=True` in Python, together with a store, the SDK asks the store for a transcript before it spawns the subprocess:

* **`resume`**: the SDK asks for the session whose ID you passed.
* **`continue: true`** or **`continue_conversation=True`**: the SDK asks for the store's newest session.

When the store returns the transcript, the SDK writes it into a temporary config directory, runs the subprocess with `CLAUDE_CONFIG_DIR` pointing there, and deletes the directory when the run ends. The local transcript that run writes is deleted with it, which is why the store holds the only durable copy on this path.

The SDK also seeds the temporary directory with files from your real config directory. What it copies differs by language:

* **TypeScript**: credentials, `.claude.json`, and your user `settings.json`. From `settings.json` it strips the keys that misbehave under a temporary config directory: `enabledPlugins`, `extraKnownMarketplaces`, its [`additionalMarketplaces`](/docs/en/settings-reference#extraknownmarketplaces) alias, and any `CLAUDE_CONFIG_DIR` in the file's `env` block. Before Agent SDK v0.3.232, the SDK didn't strip the alias. Auth configured in settings, such as [`apiKeyHelper`](/docs/en/settings-reference#apikeyhelper), works when you resume from the store. Before Agent SDK v0.3.222, the TypeScript SDK copied only credentials and `.claude.json`.
* **Python**: credentials and `.claude.json` only, so an app that authenticates through `apiKeyHelper` in your user `settings.json` fails with `Not logged in` when resuming from a store. An `apiKeyHelper` in managed or project settings still works, because Claude Code reads those files from locations that `CLAUDE_CONFIG_DIR` doesn't affect.

When the store has nothing for the session, the SDK runs under your real config directory instead, and the outcome depends on which option you passed:

* **`resume`**: both SDKs pass the ID through to the subprocess, which resumes the local transcript exactly as `resume` does without a store.
* **`continue: true`** in TypeScript: the SDK starts a fresh session.
* **`continue_conversation=True`** in Python: the SDK continues from the newest local session.

### Mirror writes are best-effort

If `append()` rejects, the SDK retries the batch up to two more times with a short backoff, for at most three attempts in total. A call that times out isn't retried, since the original call may still land. Because a retried batch can re-deliver entries that already landed, deduplicate by `entry.uuid` in your `append()` implementation, and keep every entry that has no `uuid`.

If the batch still fails, the SDK logs the error, emits a `{ type: "system", subtype: "mirror_error" }` message into the iterator, drops the batch, and continues the query. A store outage doesn't interrupt the agent, since the subprocess writes locally first. Monitor for `mirror_error` to detect store data loss. On a run [resumed from the store](#resume-from-the-store), a dropped batch has no surviving copy once the run ends.

### `getSessionMessages` returns the post-compaction chain

`getSessionMessages({ sessionStore })` returns the linked message chain the agent would see on resume. After auto-compaction, earlier turns are replaced by a summary, so a session whose store holds 503 raw entries may return 18 messages from `getSessionMessages`. For the full raw history, including pre-compaction turns and metadata entries, call `store.load(key)` directly.

### `forkSession` is not a byte copy

`forkSession({ sessionStore })` reads the source entries, rewrites every `sessionId` field and remaps message UUIDs, then appends the transformed entries under a new key. An adapter-level copy or `CopyObject` shortcut would produce a transcript that still references the old session ID, so the SDK does not use one.

### Subagent transcripts

Subagent transcripts are mirrored under `subpath: "subagents/agent-<id>"`. `listSubagents({ sessionStore })` requires the adapter to implement `listSubkeys`; `getSubagentMessages({ sessionStore })` uses it when available but falls back to the direct subpath when it is undefined. Resume also calls `listSubkeys` to restore subagent files; without it, only the main transcript is materialized.

### Retention

The SDK never deletes from your store on its own. Retention is the adapter's responsibility: use your backend's expiry or lifecycle mechanism, or run scheduled cleanup, according to your compliance requirements.

Local transcripts under `CLAUDE_CONFIG_DIR` are swept independently by the `cleanupPeriodDays` setting, following the [retention sweep rules](/docs/en/claude-directory#cleaned-up-automatically). A run [resumed from the store](#resume-from-the-store) leaves no local transcript, so for those runs your store's retention is the only retention there is.

## Supported on

The following TypeScript SDK functions accept a `sessionStore` option and operate against the store instead of the local filesystem when it is provided:

* [`query()`](/docs/en/agent-sdk/typescript#query)
* [`startup()`](/docs/en/agent-sdk/typescript#startup)
* [`listSessions()`](/docs/en/agent-sdk/typescript#listsessions)
* [`getSessionInfo()`](/docs/en/agent-sdk/typescript#getsessioninfo)
* [`getSessionMessages()`](/docs/en/agent-sdk/typescript#getsessionmessages)
* [`renameSession()`](/docs/en/agent-sdk/typescript#renamesession)
* [`tagSession()`](/docs/en/agent-sdk/typescript#tagsession)
* [`deleteSession()`](/docs/en/agent-sdk/typescript)
* [`forkSession()`](/docs/en/agent-sdk/typescript#forksession)
* [`listSubagents()`](/docs/en/agent-sdk/typescript)
* [`getSubagentMessages()`](/docs/en/agent-sdk/typescript)

In the Python SDK, set `session_store` in [`ClaudeAgentOptions`](/docs/en/agent-sdk/python#claudeagentoptions) to run `query()` against a store. The remaining operations each have a store-backed Python function that takes the store as an argument: `list_sessions_from_store()`, `get_session_info_from_store()`, `get_session_messages_from_store()`, `list_subagents_from_store()`, `get_subagent_messages_from_store()`, `rename_session_via_store()`, `tag_session_via_store()`, `delete_session_via_store()`, and `fork_session_via_store()`. `startup()` has no Python equivalent. The standalone functions documented in the [Python SDK reference](/docs/en/agent-sdk/python#functions), such as `list_sessions()`, read local session files.

## Related resources

* [Work with sessions](/docs/en/agent-sdk/sessions): Continue, resume, and fork without a custom store
* [Host the SDK](/docs/en/agent-sdk/hosting): Deployment patterns for multi-host environments
* [TypeScript `Options`](/docs/en/agent-sdk/typescript#options): Full option reference
* [Reference implementations](#reference-implementations): Runnable example adapters for an object store, a key-value store, and a database, in both SDK repositories