# Work with sessions
Source: https://code.claude.com/docs/en/agent-sdk/sessions

How sessions persist agent conversation history, and when to use continue, resume, and fork to return to a prior run.

A session is the conversation history the SDK accumulates while your agent works. It contains your prompt, every tool call the agent made, every tool result, and every response. The SDK writes it to disk automatically so you can return to it later.

Returning to a session means the agent has full context from before: files it already read, analysis it already performed, decisions it already made. You can ask a follow-up question, recover from an interruption, or branch off to try a different approach.

> [!NOTE]
>
> Sessions persist the **conversation**, not the filesystem. To snapshot and revert file changes the agent made, use [file checkpointing](/docs/en/agent-sdk/file-checkpointing).

This guide covers how to pick the right approach for your app, the SDK interfaces that track sessions automatically, how to capture session IDs and use `resume` and `fork` manually, and what to know about resuming sessions across hosts.

## Choose an approach

You manage sessions when you send multiple prompts that should share context.

This table shows what to use for each kind of app:

| What you're building | What to use |
| :- | :- |
| One-shot task: single prompt, no follow-up | Nothing extra. One `query()` call handles it. |
| Multi-turn chat in one process | [`ClaudeSDKClient` (Python) or `continue: true` (TypeScript)](#automatic-session-management). The SDK tracks the session for you with no ID handling. |
| Pick up where you left off after a process restart | `continue_conversation=True` (Python) / `continue: true` (TypeScript). Resumes the most recent session in the directory, no ID needed. |
| Resume a specific past session (not the most recent) | Capture the session ID and pass it to `resume`. |
| Try an alternative approach without losing the original | [Fork the session](#fork-to-explore-alternatives). |
| Task with no local transcript | To skip the transcript, set the [`persistSession`](/docs/en/agent-sdk/typescript#options) option to `false` in TypeScript, or set the [`CLAUDE_CODE_SKIP_PROMPT_HISTORY`](/docs/en/env-vars) variable to `1` in the `env` option in Python. You then can't resume the session, and some session files are [still saved to disk](/docs/en/claude-directory#plaintext-storage). |

### Continue, resume, and fork

Continue, resume, and fork are option fields you set on `query()` ([`ClaudeAgentOptions`](/docs/en/agent-sdk/python#claudeagentoptions) in Python, [`Options`](/docs/en/agent-sdk/typescript#options) in TypeScript).

**Continue** and **resume** both pick up an existing session and add to it. The difference is how they find that session:

* **Continue** finds the most recent session in the current directory. You don't track anything. Works well when your app runs one conversation at a time.
* **Resume** takes a specific session ID. You track the ID. Required when you have multiple sessions (for example, one per user in a multi-user app) or want to return to one that isn't the most recent.

**Fork** is different: it creates a new session that starts with a copy of the original's history. The original stays unchanged. Use fork to try a different direction while keeping the option to go back.

## Automatic session management

Both SDKs offer an interface that tracks session state for you across calls, so you don't pass IDs around manually. Use these for multi-turn conversations within a single process.

### Python: `ClaudeSDKClient`

[`ClaudeSDKClient`](/docs/en/agent-sdk/python#claudesdkclient) handles session IDs internally. Each call to `client.query()` automatically continues the same session. Call [`client.receive_response()`](/docs/en/agent-sdk/python#claudesdkclient) to iterate over the messages for the current query. Use the client as an async context manager so connection setup and teardown are handled for you, or call `connect()` and `disconnect()` manually.

This example runs two queries against the same `client`. The first asks the agent to analyze a module; the second asks it to refactor that module. Because both calls go through the same client instance, the second query has full context from the first without any explicit `resume` or session ID:

```python Python theme={null}
import asyncio
from claude_agent_sdk import (
    ClaudeSDKClient,
    ClaudeAgentOptions,
    AssistantMessage,
    ResultMessage,
    TextBlock,
)


def print_response(message):
    """Print only the human-readable parts of a message."""
    if isinstance(message, AssistantMessage):
        for block in message.content:
            if isinstance(block, TextBlock):
                print(block.text)
    elif isinstance(message, ResultMessage):
        cost = (
            f"${message.total_cost_usd:.4f}"
            if message.total_cost_usd is not None
            else "N/A"
        )
        print(f"[done: {message.subtype}, cost: {cost}]")


async def main():
    options = ClaudeAgentOptions(
        allowed_tools=["Read", "Edit", "Glob", "Grep"],
    )

    async with ClaudeSDKClient(options=options) as client:
        # First query: client captures the session ID internally
        await client.query("Analyze the auth module")
        async for message in client.receive_response():
            print_response(message)

        # Second query: automatically continues the same session
        await client.query("Now refactor it to use JWT")
        async for message in client.receive_response():
            print_response(message)


asyncio.run(main())
```

Each query prints the agent's text response followed by a status line from the result message, such as `[done: success, cost: $0.0042]`.

See the [Python SDK reference](/docs/en/agent-sdk/python#choosing-between-query-and-claudesdkclient) for details on when to use `ClaudeSDKClient` vs the standalone `query()` function.

### TypeScript: `continue: true`

The TypeScript SDK doesn't have a session-holding client object like Python's `ClaudeSDKClient`. Instead, pass `continue: true` on each subsequent `query()` call and the SDK picks up the most recent session in the current directory. No ID tracking required.

This example makes two separate `query()` calls. The first creates a fresh session; the second sets `continue: true`, which tells the SDK to find and resume the most recent session on disk. The agent has full context from the first call:

```typescript TypeScript theme={null}
import { query } from "@anthropic-ai/claude-agent-sdk";

// First query: creates a new session
try {
  for await (const message of query({
    prompt: "Analyze the auth module",
    options: { allowedTools: ["Read", "Glob", "Grep"] }
  })) {
    if (message.type === "result" && message.subtype === "success") {
      console.log(message.result);
    }
  }
} catch (error) {
  // A single-shot query() throws after yielding an error result,
  // so the follow-up query below still runs.
  console.error(`Session ended with an error: ${error}`);
}

// Second query: continue: true resumes the most recent session
for await (const message of query({
  prompt: "Now refactor it to use JWT",
  options: {
    continue: true,
    allowedTools: ["Read", "Edit", "Write", "Glob", "Grep"]
  }
})) {
  if (message.type === "result" && message.subtype === "success") {
    console.log(message.result);
  }
}
```

> [!NOTE]
>
> The experimental [V2 session API](/docs/en/agent-sdk/typescript-v2-preview), which provided `createSession()` with a `send` / `stream` pattern, was removed in TypeScript Agent SDK 0.3.142. Use the `query()` function and the session options described on this page instead.

## Use session options with `query()`

### Capture the session ID

Resume and fork require a session ID. Read it from the `session_id` field on the result message ([`ResultMessage`](/docs/en/agent-sdk/python#resultmessage) in Python, [`SDKResultMessage`](/docs/en/agent-sdk/typescript#sdkresultmessage) in TypeScript), which is present on every result regardless of success or error. In TypeScript the ID is also available earlier as a direct field on the init `SystemMessage`; in Python it's nested inside `SystemMessage.data`.

```python Python theme={null}
import asyncio
from claude_agent_sdk import query, ClaudeAgentOptions, ResultMessage


async def main():
    session_id = None

    try:
        async for message in query(
            prompt="Analyze the auth module and suggest how to refactor it to use JWT",
            options=ClaudeAgentOptions(
                allowed_tools=["Read", "Glob", "Grep"],
            ),
        ):
            if isinstance(message, ResultMessage):
                session_id = message.session_id
                if message.subtype == "success":
                    print(message.result)
    except Exception as error:
        # A single-shot query() raises after yielding an error result. If the
        # failure was an error result, the loop above already captured session_id;
        # connection or process failures yield no result message, so session_id stays None.
        print(f"Session ended with an error: {error}")

    print(f"Session ID: {session_id}")
    return session_id


session_id = asyncio.run(main())
```

```typescript TypeScript theme={null}
import { query } from "@anthropic-ai/claude-agent-sdk";

let sessionId: string | undefined;

try {
  for await (const message of query({
    prompt: "Analyze the auth module and suggest how to refactor it to use JWT",
    options: { allowedTools: ["Read", "Glob", "Grep"] }
  })) {
    if (message.type === "result") {
      sessionId = message.session_id;
      if (message.subtype === "success") {
        console.log(message.result);
      }
    }
  }
} catch (error) {
  // A single-shot query() throws after yielding an error result. If the
  // failure was an error result, the loop above already captured sessionId;
  // connection or process failures yield no result message, so sessionId stays undefined.
  console.error(`Session ended with an error: ${error}`);
}

console.log(`Session ID: ${sessionId}`);
```

When the query completes, the script prints the agent's response followed by a line such as `Session ID: 5b3f2c1a-8d4e-4f6b-9a7c-2e1d0f9b8a6c`. In the next sections, you pass this ID to `resume`.

### Resume by ID

Pass a session ID to `resume` to return to that specific session. The agent picks up with full context from wherever the session left off. Common reasons to resume:

* **Follow up on a completed task.** The agent already analyzed something; now you want it to act on that analysis without re-reading files.
* **Recover from a limit.** The first run ended with `error_max_turns` or `error_max_budget_usd` (see [Handle the result](/docs/en/agent-sdk/agent-loop#handle-the-result)); resume with a higher limit. In a single-shot `query()` call the SDK raises after yielding that error result, so catch the error before resuming.
* **Restart your process.** You captured the ID before shutdown and want to restore the conversation.

This example resumes the session from [Capture the session ID](#capture-the-session-id) with a follow-up prompt. Because you're resuming, the agent already has the prior analysis in context:

```python Python theme={null}
import asyncio
from claude_agent_sdk import query, ClaudeAgentOptions, ResultMessage

session_id = "..."  # The ID you captured in the previous example


async def main():
    # Earlier session analyzed the code; now build on that analysis
    async for message in query(
        prompt="Now implement the refactoring you suggested",
        options=ClaudeAgentOptions(
            resume=session_id,
            allowed_tools=["Read", "Edit", "Write", "Glob", "Grep"],
        ),
    ):
        if isinstance(message, ResultMessage) and message.subtype == "success":
            print(message.result)


asyncio.run(main())
```

```typescript TypeScript theme={null}
import { query } from "@anthropic-ai/claude-agent-sdk";

const sessionId = "..."; // The ID you captured in the previous example

// Earlier session analyzed the code; now build on that analysis
for await (const message of query({
  prompt: "Now implement the refactoring you suggested",
  options: {
    resume: sessionId,
    allowedTools: ["Read", "Edit", "Write", "Glob", "Grep"]
  }
})) {
  if (message.type === "result" && message.subtype === "success") {
    console.log(message.result);
  }
}
```

You should see a response that builds on the earlier analysis instead of starting fresh. That confirms the agent resumed the session with its prior context intact.

> [!TIP]
>
> Claude Code stores sessions under `~/.claude/projects/<encoded-cwd>/*.jsonl`. If you set the `CLAUDE_CONFIG_DIR` environment variable, look under `$CLAUDE_CONFIG_DIR/projects/` instead.
>
> To find your session's directory, replace every non-alphanumeric character in the absolute working directory with `-`: `/Users/me/proj` becomes `-Users-me-proj`. For a working directory whose converted name exceeds 200 characters, Claude Code [truncates the name and appends a hash](/docs/en/sessions#where-transcripts-are-stored), so match the first 200 characters of the converted name when you list `projects/`.
>
> &#xA;If you set [`CLAUDE_CODE_PROJECT_DIR_NAME`](/docs/en/sessions#name-the-project-directory-yourself) beside `CLAUDE_CONFIG_DIR`, look under that name in `projects/` instead. Requires TypeScript Agent SDK v0.3.234 or later, or Python Agent SDK v0.2.140 or later.
>
> You can resume from any working directory:
>
> * **Cross-directory lookup**: Claude Code searches beyond the current project directory to find the ID; see [Resume a session](/docs/en/sessions#where-the-session-picker-looks) for the exact lookup order and how duplicate copies are handled.
> * **Same machine only**: the session file still needs to exist on the current machine.
>
> Before v2.1.223, the lookup was scoped to the current project directory and its git worktrees; SDK versions that bundle an older CLI still behave this way.

To resume sessions across machines or in serverless environments, mirror transcripts to shared storage with a [`SessionStore` adapter](/docs/en/agent-sdk/session-storage).

### Fork to explore alternatives

Forking creates a new session that starts with a copy of the original's history but diverges from that point. The fork gets its own session ID; the original's ID and history stay unchanged. You end up with two independent sessions you can resume separately.

> [!NOTE]
>
> Forking branches the conversation history, not the filesystem. If a forked agent edits files, those changes are real and visible to any session working in the same directory. To branch and revert file changes, use [file checkpointing](/docs/en/agent-sdk/file-checkpointing).

This example builds on [Capture the session ID](#capture-the-session-id): you've already analyzed an auth module in `session_id` and want to explore OAuth2 without losing the JWT-focused thread. The first block forks the session and captures the fork's ID (`forked_id`); the second block resumes the original `session_id` to continue down the JWT path. You now have two session IDs pointing at two separate histories:

```python Python theme={null}
import asyncio
from claude_agent_sdk import query, ClaudeAgentOptions, ResultMessage

session_id = "..."  # The ID you captured in the previous example


async def main():
    # Fork: branch from session_id into a new session
    forked_id = None
    try:
        async for message in query(
            prompt="Instead of JWT, outline how OAuth2 would work for the auth module",
            options=ClaudeAgentOptions(
                resume=session_id,
                fork_session=True,
                max_turns=5,
            ),
        ):
            if isinstance(message, ResultMessage):
                forked_id = message.session_id  # The fork's ID, distinct from session_id
                if message.subtype == "success":
                    print(message.result)
    except Exception as error:
        # A single-shot query() raises after yielding an error result. If the
        # failure was an error result, forked_id was already captured by the
        # loop above; connection or process failures yield no result message.
        print(f"Session ended with an error: {error}")

    print(f"Forked session: {forked_id}")

    # Original session is untouched; resuming it continues the JWT thread
    try:
        async for message in query(
            prompt="Continue with the JWT approach",
            options=ClaudeAgentOptions(resume=session_id),
        ):
            if isinstance(message, ResultMessage) and message.subtype == "success":
                print(message.result)
    except Exception as error:
        # A single-shot query() raises after yielding an error result.
        print(f"Session ended with an error: {error}")


asyncio.run(main())
```

```typescript TypeScript theme={null}
import { query } from "@anthropic-ai/claude-agent-sdk";

const sessionId = "..."; // The ID you captured in the previous example

// Fork: branch from sessionId into a new session
let forkedId: string | undefined;

try {
  for await (const message of query({
    prompt: "Instead of JWT, outline how OAuth2 would work for the auth module",
    options: {
      resume: sessionId,
      forkSession: true,
      maxTurns: 5
    }
  })) {
    if (message.type === "system" && message.subtype === "init") {
      forkedId = message.session_id; // The fork's ID, distinct from sessionId
    }
    if (message.type === "result" && message.subtype === "success") {
      console.log(message.result);
    }
  }
} catch (error) {
  // A single-shot query() throws after yielding an error result. If the
  // failure was an error result, forkedId was already captured by the loop
  // above; connection or process failures yield no result message.
  console.error(`Session ended with an error: ${error}`);
}

console.log(`Forked session: ${forkedId}`);

// Original session is untouched; resuming it continues the JWT thread
try {
  for await (const message of query({
    prompt: "Continue with the JWT approach",
    options: { resume: sessionId }
  })) {
    if (message.type === "result" && message.subtype === "success") {
      console.log(message.result);
    }
  }
} catch (error) {
  // A single-shot query() throws after yielding an error result.
  console.error(`Session ended with an error: ${error}`);
}
```

You should see that `forkedId` differs from the original session ID. Resuming the original session still continues the JWT thread, which confirms the fork did not modify the original history.

## Resume across hosts

Session files are local to the machine that created them. To resume a session on a different host (CI workers, ephemeral containers, serverless), pass a session store or move the session file. You can also pass results into a fresh session:

* **Pass a session store.** Attach a [`sessionStore` / `session_store` adapter](/docs/en/agent-sdk/session-storage) so the SDK mirrors transcripts to your own backend and another host can resume them. The store lookup key derives from the working directory, so resume from a `cwd` matching the original run's.

* **Move the session file.** Persist `~/.claude/projects/<encoded-cwd>/<session-id>.jsonl` from the first run and restore it inside any directory under `~/.claude/projects/` on the new host before calling `resume`.

  Claude Code searches beyond the current project directory to find the ID; see [Resume a session](/docs/en/sessions#where-the-session-picker-looks) for the exact lookup order and how duplicate copies are handled. Before v2.1.223, the lookup was scoped to the current project directory and its git worktrees; SDK versions that bundle an older CLI still behave this way.

* **Don't rely on session resume.** Capture the results you need (analysis output, decisions, file diffs) as application state and pass them into a fresh session's prompt. This is often more robust than shipping transcript files around.

Both SDKs expose functions for enumerating sessions on disk and reading their messages: [`listSessions()`](/docs/en/agent-sdk/typescript#listsessions) and [`getSessionMessages()`](/docs/en/agent-sdk/typescript#getsessionmessages) in TypeScript, [`list_sessions()`](/docs/en/agent-sdk/python#list_sessions) and [`get_session_messages()`](/docs/en/agent-sdk/python#get_session_messages) in Python. Use them to build custom session pickers, cleanup logic, or transcript viewers.

Both SDKs also expose functions for looking up and mutating individual sessions: [`get_session_info()`](/docs/en/agent-sdk/python#get_session_info), [`rename_session()`](/docs/en/agent-sdk/python#rename_session), and [`tag_session()`](/docs/en/agent-sdk/python#tag_session) in Python, and [`getSessionInfo()`](/docs/en/agent-sdk/typescript#getsessioninfo), [`renameSession()`](/docs/en/agent-sdk/typescript#renamesession), and [`tagSession()`](/docs/en/agent-sdk/typescript#tagsession) in TypeScript. Use them to organize sessions by tag or give them human-readable titles.

## Related resources

* [How the agent loop works](/docs/en/agent-sdk/agent-loop): Understand turns, messages, and context accumulation within a session
* [File checkpointing](/docs/en/agent-sdk/file-checkpointing): Snapshot and revert file changes the agent made within a session
* [Python `ClaudeAgentOptions`](/docs/en/agent-sdk/python#claudeagentoptions): Full session option reference for Python
* [TypeScript `Options`](/docs/en/agent-sdk/typescript#options): Full session option reference for TypeScript