# Extend agents with skills
Source: https://code.claude.com/docs/en/agent-sdk/skills

Control which skills Claude can invoke in Claude Agent SDK sessions, dispatch commands by name, and author skills your sessions discover

Agent Skills extend Claude with specialized capabilities that Claude invokes when relevant. Skills are packaged as `SKILL.md` files containing instructions, descriptions, and optional supporting resources. This page also covers [commands in Agent SDK sessions](#commands-in-agent-sdk-sessions).

For more information about skills, including benefits, architecture, and authoring guidelines, see the [Agent Skills overview](https://platform.claude.com/docs/en/agents-and-tools/agent-skills/overview).

## How skills work with the Agent SDK

When using the Claude Agent SDK, skills are:

* **Defined as filesystem artifacts**: you create each skill as a `SKILL.md` file in its own directory, such as `.claude/skills/<name>/SKILL.md`
* **Loaded from filesystem**: the SDK loads skills from the filesystem locations governed by `settingSources` (TypeScript) or `setting_sources` (Python)
* **Automatically discovered**: once filesystem settings load, the SDK discovers skill metadata at startup from user and project directories, and loads the full content when Claude invokes the skill
* **Model-invoked**: Claude autonomously chooses when to use them based on context
* **User-invoked**: you dispatch a skill directly by sending `/<name>` in a prompt. See [Commands in Agent SDK sessions](#commands-in-agent-sdk-sessions)
* **Scoped via the `skills` option**: discovered skills are enabled by default. Pass a list of skill names, `"all"`, or `[]` to control which skills Claude can invoke

Unlike subagents, which you can define in the [`agents` option](/docs/en/agent-sdk/subagents#programmatic-definition-recommended), you create skills as files on disk. The SDK doesn't provide a programmatic API for registering them.

> [!NOTE]
>
> Skills are discovered through the filesystem setting sources. With default `query()` options, the SDK loads user and project sources, so skills in `~/.claude/skills/`, `<cwd>/.claude/skills/`, and `.claude/skills/` in any parent directory of `<cwd>` up to the repository root are available. The project source also covers `<dir>/.claude/skills/` in each directory you pass through `additionalDirectories` (TypeScript) or `add_dirs` (Python), because the SDK passes those directories to Claude Code as [`--add-dir`](/docs/en/skills#skills-from-additional-directories). If you set `settingSources` explicitly, include `'project'` to keep project and added-directory skills and `'user'` to keep your personal skills, or use the [`plugins` option](/docs/en/agent-sdk/plugins) to load skills from a specific path.

## Use skills with the Agent SDK

Set the `skills` option on `query()` to control which skills Claude can invoke in the main conversation. When omitted, discovered skills are enabled and the Skill tool is available, matching CLI behavior. Pass `"all"` to let Claude invoke every discovered skill, a list of skill names to allow only those, or `[]` to let Claude invoke none.

For example, to let Claude invoke only two named skills:

```python Python theme={null}
options = ClaudeAgentOptions(skills=["pdf", "docx"])
```

```typescript TypeScript theme={null}
const options = { skills: ["pdf", "docx"] };
```

### Set up skills in a session

When you set `skills`, the SDK adds the skills you enable to `allowedTools` automatically. If you also pass an explicit `tools` list, include `"Skill"` in that list so Claude can invoke skills.

Once configured, Claude automatically discovers skills from the filesystem and invokes them when relevant to the user's request.

The following example enables every discovered skill in a session and pre-approves the tools that skills commonly need. The example sets `cwd` to the process's current working directory, so run it from inside a project that has a `.claude/skills/` directory in the current directory or any parent up to the repository root:

```python Python theme={null}
import asyncio
import os

from claude_agent_sdk import query, ClaudeAgentOptions


async def main():
    options = ClaudeAgentOptions(
        cwd=os.getcwd(),  # .claude/skills/ here or in a parent directory
        setting_sources=["user", "project"],  # Load skills from filesystem
        skills="all",  # Let Claude invoke every discovered skill
        allowed_tools=["Read", "Write", "Bash"],
    )

    async for message in query(
        prompt="Help me process this PDF document", options=options
    ):
        print(message)


asyncio.run(main())
```

```typescript TypeScript theme={null}
import { query } from "@anthropic-ai/claude-agent-sdk";

for await (const message of query({
  prompt: "Help me process this PDF document",
  options: {
    cwd: process.cwd(), // .claude/skills/ here or in a parent directory
    settingSources: ["user", "project"], // Load skills from filesystem
    skills: "all", // Let Claude invoke every discovered skill
    allowedTools: ["Read", "Write", "Bash"]
  }
})) {
  console.log(message);
}
```

### Confirm skills loaded

Near the start of the stream, the SDK yields a system message with subtype `init`. Check its `skills` array to confirm your skills loaded before Claude starts working. The array includes the user-invocable skills that you have defined with a `description` or `when_to_use` frontmatter field, along with [bundled skills included with Claude Code](/docs/en/skills#bundled-skills).

The array lists user-invocable skills only. A skill with [`user-invocable: false`](/docs/en/skills#control-who-invokes-a-skill) in its frontmatter loads and remains available to Claude, but doesn't appear in the array. The array lists the same skills whether or not they're in your `skills` list.

### Allow only specific skills

To let Claude invoke only specific skills, pass their names in the `skills` list:

* **Your own skills**: the skill's directory name
* **Plugin skills**: `plugin:skill`
* **Name clashes in `additionalDirectories` or `add_dirs`**: a skill in one of those directories gets a [prefixed name](/docs/en/skills#how-a-skill-gets-its-command-name) when its name clashes with an enterprise, personal, or project skill, or one in a directory added earlier. List it by that name. With a `verify` skill in `../api` and `../web`, added in that order, and no other `verify` skill, list them as `verify` and `web:verify`. Requires Claude Code v2.1.309 or later

The list takes exact skill names only. If an entry can't work as an exact name, `query()` rejects the list before the session starts. See [Invalid skill name error](#invalid-skill-name-error) for the name rules and the error each SDK raises.

The model doesn't see unlisted skills and the Skill tool rejects them, while their files remain on disk and stay reachable through Read and Bash. Restricting the list doesn't restrict subagents or [dispatch by name](#dispatch-commands-by-name).

To let Claude invoke every discovered skill, pass `skills: "all"` rather than a wildcard.

## Commands in Agent SDK sessions

This section is the SDK's command documentation. A command is anything you run by sending `/<name>` in a prompt. Entries on the command surface differ in what backs them:

* **Built-in commands**: execute logic coded into the Claude Code process the SDK runs, for example `/compact`
* **Bundled skills**: prompt artifacts included with Claude Code, for example `/code-review`
* **Your skills**: prompt artifacts that you author, each a directory holding a `SKILL.md` file. A user-invocable skill's name joins the surface automatically, so dispatching your own `/security-check` and running a built-in work the same way
* **Custom command files**: an older artifact form with the same behavior, flat Markdown files in `.claude/commands/` whose filenames become command names. Skills are their recommended successor

By default, both you and Claude can invoke any skill. You can restrict either path through the skill's [frontmatter](/docs/en/skills#control-who-invokes-a-skill). For definitions of command and skill, see the glossary's [Command](/docs/en/glossary#command) and [Skill](/docs/en/glossary#skill) entries. See [Commands in Claude Code](/docs/en/commands) for every built-in and [Extend Claude with skills](/docs/en/skills) for the complete guide to both artifact forms.

### Discover available commands

You can dispatch commands that work without an interactive terminal through the SDK. The `system/init` message lists the ones available in your session in its `slash_commands` field. Commands that need an interactive terminal, such as `/theme` and `/terminal-setup`, don't appear in the list. Access the field when your session starts:

```typescript TypeScript theme={null}
import { query } from "@anthropic-ai/claude-agent-sdk";

for await (const message of query({
  prompt: "Hello Claude",
  options: { maxTurns: 1 }
})) {
  if (message.type === "system" && message.subtype === "init") {
    console.log("Available commands:", message.slash_commands);
  }
}
```

```python Python theme={null}
import asyncio
from claude_agent_sdk import query, ClaudeAgentOptions, SystemMessage


async def main():
    async for message in query(prompt="Hello Claude", options=ClaudeAgentOptions(max_turns=1)):
        if isinstance(message, SystemMessage) and message.subtype == "init":
            print("Available commands:", message.data["slash_commands"])


asyncio.run(main())
```

The printed list mixes built-in commands, bundled skills, your user-invocable skills, and `.claude/commands/` files:

```text theme={null}
Available commands: ["clear", "compact", "context", "usage", "code-review", "verify", "security-check", ...]
```

A skill with [`user-invocable: false`](/docs/en/skills#control-who-invokes-a-skill) in its frontmatter doesn't appear in this list or in the `skills` array from [Confirm skills loaded](#confirm-skills-loaded). Sessions that configure [MCP servers](/docs/en/agent-sdk/mcp) can also expose [MCP prompts as commands](/docs/en/mcp#use-mcp-prompts-as-commands).

### Dispatch commands by name

To run a command, start your prompt string with `/<name>`. Dispatch doesn't depend on the `skills` option. Sending `/<name>` runs a user-invocable skill even when your `skills` list omits it. Commands that act on conversation history, such as `/compact`, need prior messages to work with.

A `/<name>` that matches neither a command in the session nor a built-in Claude Code command doesn't fail the query. Claude Code sends the prompt to Claude as an ordinary message, with a note that the command didn't run, so the query spends a model turn and returns Claude's reply. Before v2.1.274, a `/<name>` that matched nothing returned `Unknown command: /<name>` as the result without a model turn.

A `/<name>` that matches a built-in Claude Code command that isn't available in the session, such as `/theme`, returns `/theme isn't available in this environment.` as the result without a model turn.

> [!NOTE]
>
> When a command reaches the `maxTurns` / `max_turns` limit, the query ends with an error result instead of `success`. For the error-result contract, see [Handle the result](/docs/en/agent-sdk/agent-loop#handle-the-result). If your command might hit the limit, do one of these:
>
> * Set `maxTurns` high enough for the work to complete.
> * Wrap the `query()` loop in `try`/`catch` in TypeScript or `try`/`except` in Python.

### Compact history with `/compact`

The `/compact` command reduces the size of your conversation history by summarizing older messages while preserving important context. Compaction needs an existing conversation with enough prior messages to summarize. This example has a conversation first, then compacts it and reads the `compact_boundary` system message that reports the result:

```typescript TypeScript theme={null}
import { query } from "@anthropic-ai/claude-agent-sdk";

// Compaction needs existing history, so have a conversation first
try {
  for await (const message of query({
    prompt: "Explain what this project does",
    options: { maxTurns: 2 }
  })) {
    if (message.type === "result" && message.subtype === "success") {
      console.log(message.result);
    }
  }
} catch (error) {
  // A single-shot query() throws after yielding an error result,
  // so the follow-up query below still runs.
  console.error(`Session ended with an error: ${error}`);
}

// Compact the same conversation
for await (const message of query({
  prompt: "/compact",
  options: { continue: true, maxTurns: 1 }
})) {
  if (message.type === "system" && message.subtype === "compact_boundary") {
    console.log("Compaction completed");
    console.log("Pre-compaction tokens:", message.compact_metadata.pre_tokens);
    console.log("Trigger:", message.compact_metadata.trigger);
    // Example output:
    // Compaction completed
    // Pre-compaction tokens: 1842
    // Trigger: manual
  }
}
```

```python Python theme={null}
import asyncio
from claude_agent_sdk import query, ClaudeAgentOptions, ResultMessage, SystemMessage


async def main():
    # Compaction needs existing history, so have a conversation first
    try:
        async for message in query(
            prompt="Explain what this project does",
            options=ClaudeAgentOptions(max_turns=2),
        ):
            if isinstance(message, ResultMessage) and message.subtype == "success":
                print(message.result)
    except Exception as error:
        # A single-shot query() raises after yielding an error result,
        # so the follow-up query below still runs.
        print(f"Session ended with an error: {error}")

    # Compact the same conversation
    async for message in query(
        prompt="/compact",
        options=ClaudeAgentOptions(continue_conversation=True, max_turns=1),
    ):
        if isinstance(message, SystemMessage) and message.subtype == "compact_boundary":
            print("Compaction completed")
            print("Pre-compaction tokens:", message.data["compact_metadata"]["pre_tokens"])
            print("Trigger:", message.data["compact_metadata"]["trigger"])
            # Example output:
            # Compaction completed
            # Pre-compaction tokens: 1842
            # Trigger: manual


asyncio.run(main())
```

> [!NOTE]
>
> A `compact_boundary` message only arrives when compaction ran. When a continued session has messages but nothing `/compact` can summarize, the run still ends with a `success` result rather than an error, and no `compact_boundary` message arrives. The result text then carries the reason, for example `Not enough messages to compact.` when the session holds a prompt but no reply from Claude yet. A fresh one-shot `query()` call starts with empty context, so use this pattern in a session with prior turns, for example in [streaming input mode](/docs/en/agent-sdk/streaming-vs-single-mode) or when resuming a session.

### Reset context with `/clear`

The `/clear` command resets the conversation to an empty context, so subsequent prompts start with no prior conversation history. The previous conversation remains on disk. You can return to that conversation by passing its session ID to the [`resume` option](/docs/en/agent-sdk/sessions#resume-by-id).

`/clear` is useful in [streaming input mode](/docs/en/agent-sdk/streaming-vs-single-mode), where you send multiple prompts over a single connection. For one-shot calls, start a fresh `query()` instead, which begins with empty context.

## Create skills

Create each skill as a directory containing a `SKILL.md` file with YAML frontmatter and Markdown content. The `description` field determines when Claude invokes your skill.

**Example directory structure**:

```text theme={null}
.claude/skills/security-check/
└── SKILL.md
```

### Choose a discovery level

Save skills at either of the two most common [discovery levels](/docs/en/skills#where-skills-live):

* **Project skills**: `.claude/skills/`, available only in the current project
* **Personal skills**: `~/.claude/skills/`, available across all your projects

If you have existing custom command files in `.claude/commands/`, they keep working. A command file at `.claude/commands/deploy.md` creates `/deploy` and works the same way as a skill at `.claude/skills/deploy/SKILL.md` would. If a command file and a skill share a name, see [Resolve skills that share a name](/docs/en/skills#resolve-skills-that-share-a-name) for which one runs. The SDK loads `.claude/commands/` and `~/.claude/commands/` files from the same two scopes as skills. See [Extend Claude with skills](/docs/en/skills) for the complete guide to both artifact forms.

### Create and dispatch your first skill

To see the full flow, create `.claude/skills/security-check/SKILL.md`:

```markdown theme={null}
---
name: security-check
description: Run a security vulnerability scan
---

Analyze the codebase for security vulnerabilities including:
- SQL injection risks
- XSS vulnerabilities
- Exposed credentials
- Insecure configurations
```

Once the file exists, the skill is available through the SDK. Claude invokes it when a request matches its description, and you can dispatch it directly:

```typescript TypeScript theme={null}
import { query } from "@anthropic-ai/claude-agent-sdk";

for await (const message of query({
  prompt: "/security-check",
  options: { maxTurns: 10 }
})) {
  if (message.type === "result" && message.subtype === "success") {
    console.log(message.result);
  }
}
```

```python Python theme={null}
import asyncio
from claude_agent_sdk import query, ClaudeAgentOptions, ResultMessage


async def main():
    async for message in query(
        prompt="/security-check", options=ClaudeAgentOptions(max_turns=10)
    ):
        if isinstance(message, ResultMessage) and message.subtype == "success":
            print(message.result)


asyncio.run(main())
```

A successful run ends with a `success` result whose text carries the scan findings. Against a small Express app with seeded issues, the result text begins:

```text theme={null}
**Security scan of `app.js` — 4 findings (most severe first):**

1. **SQL Injection** (line 8) — `req.query.name` is concatenated directly into the SQL string. Trivially exploitable (`' OR '1'='1`, `'; DROP TABLE users;--`). **Fix:** use parameterized queries, e.g. `db.query("SELECT * FROM users WHERE name = ?", [req.query.name], cb)`.
...
```

The skill's name also appears in the init message's `slash_commands` array.

> [!NOTE]
>
> Claude Code includes bundled `code-review` and `verify` skills. If you name a `.claude/commands/` file after one of them, for example `.claude/commands/code-review.md`, the file's command shadows the bundled skill and `slash_commands` lists the name once.

## Pre-approve tools for skills

> [!NOTE]
>
> In SDK sessions, you can pre-approve tools for a project or personal skill with the skill's [`allowed-tools`](/docs/en/skills#pre-approve-tools-for-a-skill) frontmatter or with the `allowedTools` option (`allowed_tools` in Python) in your query configuration. If your organization sets [`allowManagedPermissionRulesOnly`](/docs/en/settings-reference#allowmanagedpermissionrulesonly) in managed settings, Claude Code ignores both. Skills [synced from claude.ai](/docs/en/skills#how-claude-code-handles-the-frontmatter-of-a-synced-skill) follow their own frontmatter rules.

Skills run with the session's tools. The example below pre-approves `Read`, `Grep`, and `Glob` with `allowedTools` (`allowed_tools` in Python), so Claude can inspect files while running the [security-check skill](#create-and-dispatch-your-first-skill) without stopping for approval:

```python Python theme={null}
import asyncio

from claude_agent_sdk import query, ClaudeAgentOptions

options = ClaudeAgentOptions(
    setting_sources=["user", "project"],  # Load skills from filesystem
    skills="all",
    allowed_tools=["Read", "Grep", "Glob"],
)


async def main():
    async for message in query(prompt="Check this project for security issues", options=options):
        print(message)


asyncio.run(main())
```

```typescript TypeScript theme={null}
import { query } from "@anthropic-ai/claude-agent-sdk";

for await (const message of query({
  prompt: "Check this project for security issues",
  options: {
    settingSources: ["user", "project"], // Load skills from filesystem
    skills: "all",
    allowedTools: ["Read", "Grep", "Glob"]
  }
})) {
  console.log(message);
}
```

In the stream, the skill invocation appears as a Skill tool use, followed by Read calls on the project files. The run ends with a `success` result whose text carries the findings.

The list pre-approves the named tools rather than restricting the others. For the full permission flow, including permission modes and the `canUseTool` callback, see [Permissions](/docs/en/agent-sdk/permissions).

## Troubleshooting

### Skills not found

**Check settingSources configuration**: the SDK discovers skills through the `user` and `project` setting sources. If you set `settingSources`/`setting_sources` explicitly and omit those sources, the SDK doesn't load skills:

```python Python theme={null}
# Skills not loaded: setting_sources excludes user and project
options = ClaudeAgentOptions(setting_sources=[], skills="all")

# Skills loaded: user and project sources included
options = ClaudeAgentOptions(
    setting_sources=["user", "project"],
    skills="all",
)
```

```typescript TypeScript theme={null}
// Skills not loaded: settingSources excludes user and project
const optionsWithoutSkills = {
  settingSources: [],
  skills: "all"
};

// Skills loaded: user and project sources included
const optionsWithSkills = {
  settingSources: ["user", "project"],
  skills: "all"
};
```

For which skill directories each source loads, see the [filesystem sources table](/docs/en/agent-sdk/claude-code-features#control-filesystem-settings-with-settingsources). For more details on `settingSources`/`setting_sources`, see the [TypeScript SDK reference](/docs/en/agent-sdk/typescript#settingsource) or [Python SDK reference](/docs/en/agent-sdk/python#settingsource).

**Check working directory**: the SDK loads skills from `.claude/skills/` in the `cwd` option and in every parent directory up to the repository root. Ensure `cwd` points at or below the directory containing `.claude/skills/`, within the same repository:

```python Python theme={null}
# Ensure your cwd points to the directory containing .claude/skills/
options = ClaudeAgentOptions(
    cwd="/path/to/project",  # .claude/skills/ here or in a parent directory
    setting_sources=["user", "project"],  # Loads skills from these sources
    skills="all",
)
```

```typescript TypeScript theme={null}
// Ensure your cwd points to the directory containing .claude/skills/
const options = {
  cwd: "/path/to/project", // .claude/skills/ here or in a parent directory
  settingSources: ["user", "project"], // Loads skills from these sources
  skills: "all"
};
```

See [Use skills with the Agent SDK](#use-skills-with-the-agent-sdk) for the complete pattern.

**Verify filesystem location**:

```bash theme={null}
# Check project skills
ls .claude/skills/*/SKILL.md

# Check personal skills
ls ~/.claude/skills/*/SKILL.md
```

### Skill not being used

**Check the `skills` option**: if you passed a `skills` list, confirm the skill's name is included. When Claude tries to invoke an unlisted skill, the Skill tool returns `Skill <name> is not in this session's skills allowlist`. Add the name to your list, or dispatch the skill directly by sending `/<name>` in a prompt, which works without listing.

**Check the description**: ensure it's specific and includes relevant keywords. See [Agent Skills best practices](https://platform.claude.com/docs/en/agents-and-tools/agent-skills/best-practices#writing-effective-descriptions) for guidance on writing effective descriptions.

### Invalid skill name error

When a name in your `skills` list can't work as an exact skill name, `query()` rejects the list before starting the Claude Code process. Names that trigger the rejection include:

* An empty name
* A name containing parentheses, commas, or control characters
* A name padded with whitespace
* A wildcard form such as a bare `*` or a `:*` suffix

Each SDK surfaces the rejection differently:

> [tab] TypeScript
>
> The TypeScript SDK throws an `Error` stating the rule the entry broke. For example, `skills: ["docs:*"]` throws:
>
> ```text theme={null}
> Invalid skill name "docs:*": wildcard-suffix names are not allowed; list each skill by its exact name.
> ```
>
> An empty name reports `Skill names must be non-empty strings.`
>
> Before TypeScript Agent SDK 0.3.221, the SDK didn't run this check.

> [tab] Python
>
> The Python SDK raises `ValueError` stating the rule the entry broke. For example, `skills=["docs:*"]` raises:
>
> ```text theme={null}
> ValueError: Invalid skill name 'docs:*': wildcard-suffix names are not allowed; list each skill by its exact name.
> ```
>
> An empty name reports `Skill names must be non-empty strings`.
>
> Before Python Agent SDK 0.2.129, the SDK didn't run this check.

### Additional troubleshooting

For general skills troubleshooting, such as YAML syntax errors and debugging, see the [Claude Code skills troubleshooting section](/docs/en/skills#troubleshooting).

## Next steps

The [Claude Code skills guide](/docs/en/skills) covers authoring in depth. Its guidance applies to SDK sessions. Start with these sections:

* [Frontmatter reference](/docs/en/skills#frontmatter-reference): every supported field
* [Pass arguments to skills](/docs/en/skills#pass-arguments-to-skills): `$ARGUMENTS`, `$0`, and `$1`. The [full substitution table](/docs/en/skills#available-string-substitutions) adds named arguments and the `${CLAUDE_*}` variables
* [Inject dynamic context](/docs/en/skills#inject-dynamic-context): `` !`command` `` lines that run before Claude sees the skill content
* [Choose where skills load](/docs/en/skills#where-skills-live): every skill location, plugin namespacing, and which skill runs when two share a name

## Related resources

* [Commands in Claude Code](/docs/en/commands): the full command surface, including every built-in
* [Agent Skills overview](https://platform.claude.com/docs/en/agents-and-tools/agent-skills/overview): conceptual overview, benefits, and architecture
* [Agent Skills best practices](https://platform.claude.com/docs/en/agents-and-tools/agent-skills/best-practices): authoring guidelines for effective skills
* [Agent Skills cookbook](https://platform.claude.com/cookbook/skills-notebooks-01-skills-introduction): example skills and templates
* [Subagents in the SDK](/docs/en/agent-sdk/subagents): similar filesystem-based agents with programmatic options
* [SDK overview](/docs/en/agent-sdk/overview): general SDK concepts
* [TypeScript SDK reference](/docs/en/agent-sdk/typescript): complete API documentation
* [Python SDK reference](/docs/en/agent-sdk/python): complete API documentation