# Stream responses in real-time
Source: https://code.claude.com/docs/en/agent-sdk/streaming-output

Get real-time responses from the Agent SDK as text and tool calls stream in

By default, the Agent SDK yields a complete `AssistantMessage` for each non-empty content block, such as a text block or a tool call, after Claude finishes generating that block. To receive incremental updates as text and tool calls are generated, enable partial message streaming.

> [!NOTE]
>
> These cases are covered on other pages:
>
> * **Sending messages to a running session**: see [Send messages to a running agent](/docs/en/agent-sdk/streaming-vs-single-mode)
> * **Streaming responses from the CLI**: see [stream responses using the Agent SDK via the CLI](/docs/en/headless)

## Enable streaming output

To enable streaming, set `include_partial_messages` (Python) or `includePartialMessages` (TypeScript) to `true` in your options. This causes the SDK to yield `StreamEvent` messages containing raw API events as they arrive, in addition to the usual `AssistantMessage` and `ResultMessage`.

Your code then needs to:

1. Check each message's type to distinguish `StreamEvent` from other message types
2. For `StreamEvent`, extract the `event` field and check its `type`
3. Look for `content_block_delta` events where `delta.type` is `text_delta`, which contain the actual text chunks

The example below enables streaming and prints text chunks as they arrive. Notice the nested type checks: first for `StreamEvent`, then for `content_block_delta`, then for `text_delta`:

```python Python theme={null}
from claude_agent_sdk import query, ClaudeAgentOptions
from claude_agent_sdk.types import StreamEvent
import asyncio


async def stream_response():
    options = ClaudeAgentOptions(
        include_partial_messages=True,
        allowed_tools=["Bash", "Read"],
    )

    async for message in query(prompt="List the files in my project", options=options):
        if isinstance(message, StreamEvent):
            event = message.event
            if event.get("type") == "content_block_delta":
                delta = event.get("delta", {})
                if delta.get("type") == "text_delta":
                    print(delta.get("text", ""), end="", flush=True)


asyncio.run(stream_response())
```

```typescript TypeScript theme={null}
import { query } from "@anthropic-ai/claude-agent-sdk";

for await (const message of query({
  prompt: "List the files in my project",
  options: {
    includePartialMessages: true,
    allowedTools: ["Bash", "Read"]
  }
})) {
  if (message.type === "stream_event") {
    const event = message.event;
    if (event.type === "content_block_delta") {
      if (event.delta.type === "text_delta") {
        process.stdout.write(event.delta.text);
      }
    }
  }
}
```

## StreamEvent reference

When [partial messages are enabled](#enable-streaming-output), you receive raw [Claude API streaming events](https://platform.claude.com/docs/en/build-with-claude/streaming#event-types) in the `event` field of a wrapper object. The wrapper type has a different name in each SDK:

* **Python**: [`StreamEvent`](/docs/en/agent-sdk/python#streamevent) (import from `claude_agent_sdk.types`)
* **TypeScript**: [`SDKPartialAssistantMessage`](/docs/en/agent-sdk/typescript#sdkpartialassistantmessage) with `type: 'stream_event'`

Both contain raw Claude API events, not accumulated text. You need to extract and accumulate text deltas yourself.

The `parent_tool_use_id` field is always `None` in Python and `null` in TypeScript. Stream events are emitted for the main session only; token-level deltas from subagents aren't forwarded. To attribute output to a subagent, use complete messages, which carry `parent_tool_use_id`. See [Detect subagent invocation](/docs/en/agent-sdk/subagents#detect-subagent-invocation).

Claude Code sets `user_message_uuid` on the turn's first non-ping stream event, and again when the message the turn is answering changes, under the conditions in [`user_message_uuid`](/docs/en/agent-sdk/typescript#user_message_uuid). The Python `StreamEvent` doesn't expose this field.

## Message flow

Claude Code emits an `AssistantMessage` as each non-empty content block completes, so a response with a text block and a tool call yields two `AssistantMessage` objects. Each one carries only its own content block, and both share the same message ID, which you read as `message.message.id` in TypeScript and `message.message_id` in Python. With partial messages enabled, each `AssistantMessage` arrives before that block's `content_block_stop` event, and you receive messages in this order:

```text theme={null}
StreamEvent (message_start)
StreamEvent (content_block_start) - text block
StreamEvent (content_block_delta) - text chunks...
AssistantMessage - complete text block
StreamEvent (content_block_stop)
StreamEvent (content_block_start) - tool_use block
StreamEvent (content_block_delta) - tool input chunks...
AssistantMessage - complete tool_use block
StreamEvent (content_block_stop)
StreamEvent (message_delta)
StreamEvent (message_stop)
... tool executes ...
... more streaming events for next turn ...
ResultMessage - final result
```

Without partial messages enabled, you receive all message types except `StreamEvent`. Common types include `SystemMessage` (session initialization), `AssistantMessage` (complete content blocks), `ResultMessage` (final result), and a compact boundary message indicating when conversation history was compacted (`SDKCompactBoundaryMessage` in TypeScript; `SystemMessage` with subtype `"compact_boundary"` in Python).

### Handle a stream that's cut off

If a stream is cut off mid-message, you still receive that message's `message_stop` before the turn ends. Causes of a cut-off stream include an interrupted turn, a dropped connection, and a fallback to a non-streaming request. `content_block_stop` and `message_delta` can be missing before that `message_stop`:

* **`content_block_stop`**: arrives for the block that was open, unless that block is a tool call. If `message_stop` arrives while a tool call's block is still open, treat that call's input as incomplete.
* **`message_delta`**: arrives when you interrupt the turn, and can be missing after a dropped connection or a fallback to non-streaming, so don't wait for one on a cut message.

Before Claude Code v2.1.290, a cut stream could end the turn without `message_stop`, so a reply you render from stream events could stay shown as in progress. The TypeScript Agent SDK bundles Claude Code v2.1.290 or later from v0.3.290, and the Python Agent SDK from v0.2.164. If a reply stays shown as in progress after the turn ends, update the SDK.

## Stream tool calls

Tool calls also stream incrementally. You can track when tools start, receive their input as it's generated, and see when they complete. The example below tracks the current tool being called and accumulates the JSON input as it streams in. It uses three event types:

* `content_block_start`: tool begins
* `content_block_delta` with `input_json_delta`: input chunks arrive
* `content_block_stop`: tool call complete

```python Python theme={null}
from claude_agent_sdk import query, ClaudeAgentOptions
from claude_agent_sdk.types import StreamEvent
import asyncio


async def stream_tool_calls():
    options = ClaudeAgentOptions(
        include_partial_messages=True,
        allowed_tools=["Read", "Bash"],
    )

    # Track the current tool and accumulate its input JSON
    current_tool = None
    tool_input = ""

    async for message in query(prompt="Read the README.md file", options=options):
        if isinstance(message, StreamEvent):
            event = message.event
            event_type = event.get("type")

            if event_type == "content_block_start":
                # New tool call is starting
                content_block = event.get("content_block", {})
                if content_block.get("type") == "tool_use":
                    current_tool = content_block.get("name")
                    tool_input = ""
                    print(f"Starting tool: {current_tool}")

            elif event_type == "content_block_delta":
                delta = event.get("delta", {})
                if delta.get("type") == "input_json_delta":
                    # Accumulate JSON input as it streams in
                    chunk = delta.get("partial_json", "")
                    tool_input += chunk
                    print(f"  Input chunk: {chunk}")

            elif event_type == "content_block_stop":
                # Tool call complete - show final input
                if current_tool:
                    print(f"Tool {current_tool} called with: {tool_input}")
                    current_tool = None


asyncio.run(stream_tool_calls())
```

```typescript TypeScript theme={null}
import { query } from "@anthropic-ai/claude-agent-sdk";

// Track the current tool and accumulate its input JSON
let currentTool: string | null = null;
let toolInput = "";

for await (const message of query({
  prompt: "Read the README.md file",
  options: {
    includePartialMessages: true,
    allowedTools: ["Read", "Bash"]
  }
})) {
  if (message.type === "stream_event") {
    const event = message.event;

    if (event.type === "content_block_start") {
      // New tool call is starting
      if (event.content_block.type === "tool_use") {
        currentTool = event.content_block.name;
        toolInput = "";
        console.log(`Starting tool: ${currentTool}`);
      }
    } else if (event.type === "content_block_delta") {
      if (event.delta.type === "input_json_delta") {
        // Accumulate JSON input as it streams in
        const chunk = event.delta.partial_json;
        toolInput += chunk;
        console.log(`  Input chunk: ${chunk}`);
      }
    } else if (event.type === "content_block_stop") {
      // Tool call complete - show final input
      if (currentTool) {
        console.log(`Tool ${currentTool} called with: ${toolInput}`);
        currentTool = null;
      }
    }
  }
}
```

## Build a streaming UI

This example combines text and tool streaming into a cohesive UI. It tracks whether the agent is currently executing a tool (using an `in_tool` flag) to show status indicators like `[Using Read...]` while tools run. Text streams normally when not in a tool, and tool completion triggers a "done" message. This pattern is useful for chat interfaces that need to show progress during multi-step agent tasks.

```python Python theme={null}
from claude_agent_sdk import query, ClaudeAgentOptions, ResultMessage
from claude_agent_sdk.types import StreamEvent
import asyncio
import sys


async def streaming_ui():
    options = ClaudeAgentOptions(
        include_partial_messages=True,
        allowed_tools=["Read", "Bash", "Grep"],
    )

    # Track whether we're currently in a tool call
    in_tool = False

    async for message in query(
        prompt="Find all TODO comments in the codebase", options=options
    ):
        if isinstance(message, StreamEvent):
            event = message.event
            event_type = event.get("type")

            if event_type == "content_block_start":
                content_block = event.get("content_block", {})
                if content_block.get("type") == "tool_use":
                    # Tool call is starting - show status indicator
                    tool_name = content_block.get("name")
                    print(f"\n[Using {tool_name}...]", end="", flush=True)
                    in_tool = True

            elif event_type == "content_block_delta":
                delta = event.get("delta", {})
                # Only stream text when not executing a tool
                if delta.get("type") == "text_delta" and not in_tool:
                    sys.stdout.write(delta.get("text", ""))
                    sys.stdout.flush()

            elif event_type == "content_block_stop":
                if in_tool:
                    # Tool call finished
                    print(" done", flush=True)
                    in_tool = False

        elif isinstance(message, ResultMessage):
            # Agent finished all work
            print(f"\n\n--- Complete ---")


asyncio.run(streaming_ui())
```

```typescript TypeScript theme={null}
import { query } from "@anthropic-ai/claude-agent-sdk";

// Track whether we're currently in a tool call
let inTool = false;

for await (const message of query({
  prompt: "Find all TODO comments in the codebase",
  options: {
    includePartialMessages: true,
    allowedTools: ["Read", "Bash", "Grep"]
  }
})) {
  if (message.type === "stream_event") {
    const event = message.event;

    if (event.type === "content_block_start") {
      if (event.content_block.type === "tool_use") {
        // Tool call is starting - show status indicator
        process.stdout.write(`\n[Using ${event.content_block.name}...]`);
        inTool = true;
      }
    } else if (event.type === "content_block_delta") {
      // Only stream text when not executing a tool
      if (event.delta.type === "text_delta" && !inTool) {
        process.stdout.write(event.delta.text);
      }
    } else if (event.type === "content_block_stop") {
      if (inTool) {
        // Tool call finished
        console.log(" done");
        inTool = false;
      }
    }
  } else if (message.type === "result") {
    // Agent finished all work
    console.log("\n\n--- Complete ---");
  }
}
```

## Known limitations

* **Structured output**: with partial messages enabled, the JSON streams as a tool call's unvalidated `input_json_delta` chunks, and only the validated result reaches the final `ResultMessage.structured_output`. [Recognize the StructuredOutput tool call](/docs/en/agent-sdk/structured-outputs#recognize-the-structuredoutput-tool-call) covers how that call appears in your stream.

## Next steps

Now that you can stream text and tool calls in real-time, explore these related topics:

* [Send messages to a running agent](/docs/en/agent-sdk/streaming-vs-single-mode): interrupt Claude's response or attach an image to a message
* [Structured outputs](/docs/en/agent-sdk/structured-outputs): get typed JSON responses from the agent
* [Permissions](/docs/en/agent-sdk/permissions): control which tools the agent can use