# Send messages to a running agent
Source: https://code.claude.com/docs/en/agent-sdk/streaming-vs-single-mode

Send follow-up messages and images to one Agent SDK session with streaming input, read each response, and interrupt a response to redirect Claude.

Streaming input keeps an Agent SDK session open so your application can send it more than one message while it runs. You can also attach images to a message and stop a response partway through to redirect Claude.

> [!NOTE]
>
> Streaming input covers the messages you send. To show Claude's response as it's generated, see [Stream responses in real-time](/docs/en/agent-sdk/streaming-output).

## Choose single-shot or streaming input

Choose streaming input for an application that holds a conversation with Claude, such as a chat interface. Use streaming input to attach images to a message, interrupt a response, or [switch the model or permission mode](/docs/en/agent-sdk/configuration#change-configuration-mid-session) while the session runs.

A single-shot call passes one prompt string to `query()`. The call ends after Claude answers it. Single-shot fits a single task, such as a serverless function. To follow up after that call ends, start a new call that resumes the session. For more information, see [Continue, resume, and fork](/docs/en/agent-sdk/sessions#continue-resume-and-fork).

## Send more than one message to a session

* **TypeScript**: write an [async generator](https://developer.mozilla.org/en-US/docs/Web/JavaScript/Reference/Statements/async_function%2A) that yields [`SDKUserMessage`](/docs/en/agent-sdk/typescript#sdkusermessage) objects, and pass it as the `prompt` of `query()`. Make the generator wait between yields for the next message from your user.
* **Python**: open a `ClaudeSDKClient` and pass each message to `client.query()`. Pass a string for a text message. To attach an image, pass an [async generator](https://docs.python.org/3/glossary.html#term-asynchronous-generator) that yields user message dicts.

To have Claude answer each message in its own response, wait for the previous response's [result message](#read-each-response) before you send the next one:

* **TypeScript**: have your generator await a promise. Resolve it in your `for await` loop over `query()` when the result message arrives.
* **Python**: call `client.query()` with the next message after your [`receive_response()`](/docs/en/agent-sdk/python#claudesdkclient) loop ends.

> [!NOTE]
>
> A message you send during tool calls reaches Claude after those tool calls finish. Claude then answers it and your earlier message in one response. If the turn ends first, Claude starts a new turn for it. For details, see [Turns and budget](/docs/en/agent-sdk/agent-loop#turns-and-budget).

### Send a follow-up with an image

This example sends a text question, then a follow-up with an image, and prints Claude's response to each. Before you run it, save a PNG image as `diagram.png` in your working directory:

```typescript TypeScript theme={null}
import { readFile } from "node:fs/promises";
import { query, type SDKUserMessage } from "@anthropic-ai/claude-agent-sdk";

let firstResponseDone!: () => void;
const firstResponseFinished = new Promise<void>((resolve) => {
  firstResponseDone = resolve;
});

async function* messages(): AsyncGenerator<SDKUserMessage> {
  yield {
    type: "user",
    message: {
      role: "user",
      content: "Explain in two sentences what a message queue does.",
    },
    parent_tool_use_id: null,
  };

  await firstResponseFinished;

  const image = await readFile("diagram.png");
  yield {
    type: "user",
    message: {
      role: "user",
      content: [
        { type: "text", text: "Describe this image in one sentence." },
        {
          type: "image",
          source: {
            type: "base64",
            media_type: "image/png",
            data: image.toString("base64"),
          },
        },
      ],
    },
    parent_tool_use_id: null,
  };
}

let responses = 0;
for await (const message of query({ prompt: messages() })) {
  if (message.type === "assistant") {
    for (const block of message.message.content) {
      if (block.type === "text") {
        console.log(block.text);
      }
    }
  } else if (message.type === "result") {
    responses += 1;
    console.log(`Response ${responses} finished: ${message.subtype}`);
    if (responses === 1) {
      firstResponseDone();
    }
  }
}
```

```python Python theme={null}
import asyncio
import base64
from pathlib import Path

from claude_agent_sdk import AssistantMessage, ClaudeSDKClient, ResultMessage, TextBlock


async def image_message():
    image_data = base64.b64encode(Path("diagram.png").read_bytes()).decode()
    yield {
        "type": "user",
        "message": {
            "role": "user",
            "content": [
                {"type": "text", "text": "Describe this image in one sentence."},
                {
                    "type": "image",
                    "source": {
                        "type": "base64",
                        "media_type": "image/png",
                        "data": image_data,
                    },
                },
            ],
        },
    }


async def main():
    async with ClaudeSDKClient() as client:
        await client.query("Explain in two sentences what a message queue does.")
        async for message in client.receive_response():
            if isinstance(message, AssistantMessage):
                for block in message.content:
                    if isinstance(block, TextBlock):
                        print(block.text)
            elif isinstance(message, ResultMessage):
                print(f"Response 1 finished: {message.subtype}")

        await client.query(image_message())
        async for message in client.receive_response():
            if isinstance(message, AssistantMessage):
                for block in message.content:
                    if isinstance(block, TextBlock):
                        print(block.text)
            elif isinstance(message, ResultMessage):
                print(f"Response 2 finished: {message.subtype}")


asyncio.run(main())
```

When you run either version, the example prints `Response 1 finished: success` and `Response 2 finished: success`.

If Claude didn't see your image, see [Image could not be processed](/docs/en/agent-sdk/troubleshooting#image-could-not-be-processed).

### Feed messages from a chat interface in TypeScript

Feed your user's messages to your prompt generator through a queue:

* **`pushMessage()`**: your interface's input handler calls this for each message the user sends.
* **`closeInput()`**: the handler calls this when the user closes the chat.
* **`userMessages()`**: the generator you pass as the `prompt` of `query()`.

`pushMessage()` adds each message to an array, and the generator reads from that array. When the array is empty, the generator waits until a message arrives or the chat closes:

```typescript theme={null}
import type { SDKUserMessage } from "@anthropic-ai/claude-agent-sdk";

const pending: string[] = [];
let wake: (() => void) | null = null;
let closed = false;

// The interface's input handler calls this with each message the user sends.
function pushMessage(text: string): void {
  pending.push(text);
  wake?.();
}

// The interface calls this when the user closes the chat.
function closeInput(): void {
  closed = true;
  wake?.();
}

async function* userMessages(): AsyncGenerator<SDKUserMessage> {
  while (true) {
    const text = pending.shift();
    if (text !== undefined) {
      yield { type: "user", message: { role: "user", content: text }, parent_tool_use_id: null };
    } else if (closed) {
      return;
    } else {
      await new Promise<void>((resolve) => (wake = resolve));
      wake = null;
    }
  }
}
```

Messages you push during a response can share one response. To choose when Claude reads a message you push during a response, set the message's [`priority`](/docs/en/agent-sdk/typescript#sdkusermessage) field.

## Read each response

Claude ends each response with a result message.

* **TypeScript**: the `for await` loop over `query()` yields each response's messages in order. The loop ends after the last response's result message, once your generator has returned. To match a result to the messages it answers, set a `uuid` on each message you send, and read the result's [`user_message_uuids`](/docs/en/agent-sdk/typescript#user_message_uuids).
* **Python**: start a `receive_response()` loop for each response, because each loop stops after the next [`ResultMessage`](/docs/en/agent-sdk/python#resultmessage). The client keeps the conversation's context from one message to the next. For more information, see [Automatic session management](/docs/en/agent-sdk/sessions#automatic-session-management).

The result message's `subtype` field reports how the response ended, such as `success` or `error_during_execution`.

If the last response ends in an error result:

* **TypeScript**: the loop over `query()` yields that result and then throws. Wrap the loop in `try`/`catch` to handle the exception. To keep the conversation going after the throw, start a new `query()` call that [resumes the session](/docs/en/agent-sdk/sessions#continue-resume-and-fork). While your generator still has messages to send, an error result for an earlier response doesn't throw.
* **Python**: `receive_response()` on a `ClaudeSDKClient` yields the error result without raising.

For what each result subtype means, see [Handle the result](/docs/en/agent-sdk/agent-loop#handle-the-result).

## Interrupt Claude's response

To stop a response partway through and keep the session open, call `interrupt()` on the object that runs the session:

* **TypeScript**: pass an async generator as `prompt`, save the [`Query` object](/docs/en/agent-sdk/typescript#query-object) returned by `query()`, and call `interrupt()` on it.
* **Python**: call `interrupt()` on the `ClaudeSDKClient`. If a `receive_response()` loop is reading the response, that loop ends at the interrupted response's `ResultMessage`. Send your next message after that result arrives.

When you call `interrupt()` during a response, that response ends with an `error_during_execution` result. Messages you sent before the interrupt that Claude hadn't read yet still reach Claude once the interrupted response ends. For what the TypeScript loop does when the last response is an error result, see [Read each response](#read-each-response).

This example asks Claude for a long essay. The example calls `interrupt()` three seconds after the session starts, then sends a second message to the same session once the interrupted response ends:

```typescript TypeScript theme={null}
import { query, type SDKUserMessage } from "@anthropic-ai/claude-agent-sdk";

let firstResponseDone!: () => void;
const firstResponseFinished = new Promise<void>((resolve) => {
  firstResponseDone = resolve;
});

async function* messages(): AsyncGenerator<SDKUserMessage> {
  yield {
    type: "user",
    message: {
      role: "user",
      content: "Write a 2,000-word essay on the history of the printing press.",
    },
    parent_tool_use_id: null,
  };

  await firstResponseFinished;

  yield {
    type: "user",
    message: {
      role: "user",
      content: "In one sentence, what is a prime number?",
    },
    parent_tool_use_id: null,
  };
}

const conversation = query({ prompt: messages() });

let responses = 0;
for await (const message of conversation) {
  if (message.type === "system" && message.subtype === "init" && responses === 0) {
    setTimeout(async () => {
      await conversation.interrupt();
      console.log("Interrupt sent");
    }, 3000);
  } else if (message.type === "assistant") {
    for (const block of message.message.content) {
      if (block.type === "text") {
        console.log(block.text);
      }
    }
  } else if (message.type === "result") {
    responses += 1;
    console.log(`Response ${responses} finished: ${message.subtype}`);
    if (responses === 1) {
      firstResponseDone();
    }
  }
}
```

```python Python theme={null}
import asyncio

from claude_agent_sdk import AssistantMessage, ClaudeSDKClient, ResultMessage, TextBlock


async def main():
    async with ClaudeSDKClient() as client:
        await client.query("Write a 2,000-word essay on the history of the printing press.")
        await asyncio.sleep(3)
        await client.interrupt()
        print("Interrupt sent")
        async for message in client.receive_response():
            if isinstance(message, AssistantMessage):
                for block in message.content:
                    if isinstance(block, TextBlock):
                        print(block.text)
            elif isinstance(message, ResultMessage):
                print(f"Response 1 finished: {message.subtype}")

        await client.query("In one sentence, what is a prime number?")
        async for message in client.receive_response():
            if isinstance(message, AssistantMessage):
                for block in message.content:
                    if isinstance(block, TextBlock):
                        print(block.text)
            elif isinstance(message, ResultMessage):
                print(f"Response 2 finished: {message.subtype}")


asyncio.run(main())
```

When you run either version, the first response stops partway through the essay, and the example prints `Response 1 finished: error_during_execution`. Claude then answers the second message. The output ends with `Response 2 finished: success`.

## Next steps

* [Stream responses in real-time](/docs/en/agent-sdk/streaming-output): show text and tool calls as Claude generates them
* [Handle approvals and user input](/docs/en/agent-sdk/user-input): answer Claude's permission requests and clarifying questions
* [Change configuration mid-session](/docs/en/agent-sdk/configuration#change-configuration-mid-session): switch the model or permission mode while the session runs
* [`Query` object](/docs/en/agent-sdk/typescript#query-object) in TypeScript and [`ClaudeSDKClient`](/docs/en/agent-sdk/python#claudesdkclient) in Python: the methods that send messages to a running session or control it
* [Work with sessions](/docs/en/agent-sdk/sessions): resume, continue, or fork a conversation