# Get structured output from agents
Source: https://code.claude.com/docs/en/agent-sdk/structured-outputs

Return validated JSON from agent workflows using JSON Schema, Zod, or Pydantic. Get type-safe, structured data after multi-turn tool use.

Structured outputs let you define the exact shape of data you want back from an agent. The agent can use any tools it needs to complete the task, and you still get validated JSON matching your schema at the end. Define a [JSON Schema](https://json-schema.org/understanding-json-schema/about) for the structure you need, and the SDK validates the output against it, re-prompting on mismatch. If validation does not succeed within the retry limit, the result is an error instead of structured data; see [Error handling](#error-handling).

For full type safety, use [Zod](#type-safe-schemas-with-zod-and-pydantic) (TypeScript) or [Pydantic](#type-safe-schemas-with-zod-and-pydantic) (Python) to define your schema and get strongly typed objects back.

## Why structured outputs?

Agents return free-form text by default, which works for chat but not when you need to use the output programmatically. Structured outputs give you typed data you can pass directly to your application logic, database, or UI components.

Consider a recipe app where an agent searches the web and brings back recipes. Without structured outputs, you get free-form text that you'd need to parse yourself. With structured outputs, you define the shape you want and get typed data you can use directly in your app.

> [accordion] Without structured outputs
>
> ```text theme={null}
> Here's a classic chocolate chip cookie recipe!
>
> **Chocolate Chip Cookies**
> Prep time: 15 minutes | Cook time: 10 minutes
>
> Ingredients:
> - 2 1/4 cups all-purpose flour
> - 1 cup butter, softened
> ...
> ```
>
> To use this in your app, you'd need to parse out the title, convert "15 minutes" to a number, separate ingredients from instructions, and handle inconsistent formatting across responses.

> [accordion] With structured outputs
>
> ```jsonc theme={null}
> {
>   "name": "Chocolate Chip Cookies",
>   "prep_time_minutes": 15,
>   "cook_time_minutes": 10,
>   "ingredients": [
>     { "item": "all-purpose flour", "amount": 2.25, "unit": "cups" },
>     { "item": "butter, softened", "amount": 1, "unit": "cup" }
>     // ...
>   ],
>   "steps": ["Preheat oven to 375°F", "Cream butter and sugar" /* ... */]
> }
> ```
>
> Typed data you can use directly in your UI.

## Quick start

To use structured outputs, define a [JSON Schema](https://json-schema.org/understanding-json-schema/about) describing the shape of data you want, then pass it to `query()` via the `outputFormat` option (TypeScript) or `output_format` option (Python). When the agent finishes, the result message includes a `structured_output` field with validated data matching your schema.

Before running the examples on this page, install the Claude Agent SDK by following the [quickstart](/docs/en/agent-sdk/quickstart#setup). The example below asks the agent to research Anthropic and return the company name, year founded, and headquarters as structured output.

```typescript TypeScript theme={null}
import { query } from "@anthropic-ai/claude-agent-sdk";

// Define the shape of data you want back
const schema = {
  type: "object",
  properties: {
    company_name: { type: "string" },
    founded_year: { type: "number" },
    headquarters: { type: "string" }
  },
  required: ["company_name"]
};

try {
  for await (const message of query({
    prompt: "Research Anthropic and provide key company information",
    options: {
      outputFormat: {
        type: "json_schema",
        schema: schema
      }
    }
  })) {
    // The result message contains structured_output with validated data
    if (message.type === "result" && message.subtype === "success" && !message.is_error && message.structured_output) {
      console.log(message.structured_output);
      // { company_name: "Anthropic", founded_year: 2021, headquarters: "San Francisco, CA" }
    }
  }
} catch (error) {
  // A single-shot query() throws after yielding an error result, such as
  // error_max_structured_output_retries; see the Error handling section.
  console.error(`Session ended with an error: ${error}`);
}
```

```python Python theme={null}
import asyncio
from claude_agent_sdk import query, ClaudeAgentOptions, ResultMessage

# Define the shape of data you want back
schema = {
    "type": "object",
    "properties": {
        "company_name": {"type": "string"},
        "founded_year": {"type": "number"},
        "headquarters": {"type": "string"},
    },
    "required": ["company_name"],
}


async def main():
    try:
        async for message in query(
            prompt="Research Anthropic and provide key company information",
            options=ClaudeAgentOptions(
                output_format={"type": "json_schema", "schema": schema}
            ),
        ):
            # The result message contains structured_output with validated data
            if (
                isinstance(message, ResultMessage)
                and not message.is_error
                and message.structured_output
            ):
                print(message.structured_output)
                # {'company_name': 'Anthropic', 'founded_year': 2021, 'headquarters': 'San Francisco, CA'}
    except Exception as error:
        # A single-shot query() raises after yielding an error result, such as
        # error_max_structured_output_retries; see the Error handling section.
        print(f"Session ended with an error: {error}")


asyncio.run(main())
```

## Type-safe schemas with Zod and Pydantic

Instead of writing JSON Schema by hand, you can use [Zod](https://zod.dev/) (TypeScript) or [Pydantic](https://docs.pydantic.dev/latest/) (Python) to define your schema. These libraries generate the JSON Schema for you and let you parse the response into a fully-typed object you can use throughout your codebase with autocomplete and type checking.

The example below defines a schema for a feature implementation plan with a summary, list of steps (each with complexity level), and potential risks. The agent plans the feature and returns a typed `FeaturePlan` object. You can then access properties like `plan.summary` and iterate over `plan.steps` with full type safety.

The SDK validates schemas with JSON Schema draft-07, so schemas that declare a newer version are rejected. Zod targets draft 2020-12 by default, so pass `target: "draft-7"` when converting your schema.

```typescript TypeScript theme={null}
import { z } from "zod";
import { query } from "@anthropic-ai/claude-agent-sdk";

// Define schema with Zod
const FeaturePlan = z.object({
  feature_name: z.string(),
  summary: z.string(),
  steps: z.array(
    z.object({
      step_number: z.number(),
      description: z.string(),
      estimated_complexity: z.enum(["low", "medium", "high"])
    })
  ),
  risks: z.array(z.string())
});

type FeaturePlan = z.infer<typeof FeaturePlan>;

// Convert to JSON Schema using the draft-07 target the SDK expects
const schema = z.toJSONSchema(FeaturePlan, { target: "draft-7" });

// Use in query
try {
  for await (const message of query({
    prompt:
      "Plan how to add dark mode support to a React app. Break it into implementation steps.",
    options: {
      outputFormat: {
        type: "json_schema",
        schema: schema
      }
    }
  })) {
    if (message.type === "result" && message.subtype === "success" && !message.is_error && message.structured_output) {
      // Validate and get fully typed result
      const parsed = FeaturePlan.safeParse(message.structured_output);
      if (parsed.success) {
        const plan: FeaturePlan = parsed.data;
        console.log(`Feature: ${plan.feature_name}`);
        console.log(`Summary: ${plan.summary}`);
        plan.steps.forEach((step) => {
          console.log(`${step.step_number}. [${step.estimated_complexity}] ${step.description}`);
        });
      }
    }
  }
} catch (error) {
  // A single-shot query() throws after yielding an error result, such as
  // error_max_structured_output_retries; see the Error handling section.
  console.error(`Session ended with an error: ${error}`);
}
```

```python Python theme={null}
import asyncio
from pydantic import BaseModel
from claude_agent_sdk import query, ClaudeAgentOptions, ResultMessage


class Step(BaseModel):
    step_number: int
    description: str
    estimated_complexity: str  # 'low', 'medium', 'high'


class FeaturePlan(BaseModel):
    feature_name: str
    summary: str
    steps: list[Step]
    risks: list[str]


async def main():
    try:
        async for message in query(
            prompt="Plan how to add dark mode support to a React app. Break it into implementation steps.",
            options=ClaudeAgentOptions(
                output_format={
                    "type": "json_schema",
                    "schema": FeaturePlan.model_json_schema(),
                }
            ),
        ):
            if (
                isinstance(message, ResultMessage)
                and not message.is_error
                and message.structured_output
            ):
                # Validate and get fully typed result
                plan = FeaturePlan.model_validate(message.structured_output)
                print(f"Feature: {plan.feature_name}")
                print(f"Summary: {plan.summary}")
                for step in plan.steps:
                    print(
                        f"{step.step_number}. [{step.estimated_complexity}] {step.description}"
                    )
    except Exception as error:
        # A single-shot query() raises after yielding an error result, such as
        # error_max_structured_output_retries; see the Error handling section.
        print(f"Session ended with an error: {error}")


asyncio.run(main())
```

## Output format configuration

The `outputFormat` (TypeScript) or `output_format` (Python) option accepts an object with:

* `type`: Set to `"json_schema"` for structured outputs
* `schema`: A [JSON Schema](https://json-schema.org/understanding-json-schema/about) object defining your output structure. You can generate this from a Zod schema with `z.toJSONSchema(schema, { target: "draft-7" })` or a Pydantic model with `.model_json_schema()`

The SDK supports standard JSON Schema features including all basic types (object, array, string, number, boolean, null), `enum`, `const`, `required`, nested objects, and `$ref` definitions. For the full list of supported features and limitations, see [JSON Schema limitations](https://platform.claude.com/docs/en/build-with-claude/structured-outputs#json-schema-limitations).

A schema that isn't valid JSON Schema fails the run at startup with an error naming the problem. Before v2.1.205, an invalid schema was silently ignored and the agent returned unstructured text.

The `format` keyword, such as `"format": "email"`, is accepted as an annotation and isn't enforced by the SDK's validator. Before v2.1.205, any schema containing `format` was treated as invalid.

## Example: TODO tracking agent

This example demonstrates how structured outputs work with multi-step tool use. The agent needs to find TODO comments in the codebase, then look up git blame information for each one. It autonomously decides which tools to use (Grep to search, Bash to run git commands) and combines the results into a single structured response.

The schema includes optional fields (`author` and `date`) since git blame information might not be available for all files. The agent fills in what it can find and omits the rest.

```typescript TypeScript theme={null}
import { query } from "@anthropic-ai/claude-agent-sdk";

// Define structure for TODO extraction
const todoSchema = {
  type: "object",
  properties: {
    todos: {
      type: "array",
      items: {
        type: "object",
        properties: {
          text: { type: "string" },
          file: { type: "string" },
          line: { type: "number" },
          author: { type: "string" },
          date: { type: "string" }
        },
        required: ["text", "file", "line"]
      }
    },
    total_count: { type: "number" }
  },
  required: ["todos", "total_count"]
};

// Agent uses Grep to find TODOs, Bash to get git blame info
try {
  for await (const message of query({
    prompt: "Find all TODO comments in this codebase and identify who added them",
    options: {
      outputFormat: {
        type: "json_schema",
        schema: todoSchema
      }
    }
  })) {
    if (message.type === "result" && message.subtype === "success" && !message.is_error && message.structured_output) {
      const data = message.structured_output as { total_count: number; todos: Array<{ file: string; line: number; text: string; author?: string; date?: string }> };
      console.log(`Found ${data.total_count} TODOs`);
      data.todos.forEach((todo) => {
        console.log(`${todo.file}:${todo.line} - ${todo.text}`);
        if (todo.author) {
          console.log(`  Added by ${todo.author} on ${todo.date}`);
        }
      });
    }
  }
} catch (error) {
  // A single-shot query() throws after yielding an error result, such as
  // error_max_structured_output_retries; see the Error handling section.
  console.error(`Session ended with an error: ${error}`);
}
```

```python Python theme={null}
import asyncio
from claude_agent_sdk import query, ClaudeAgentOptions, ResultMessage

# Define structure for TODO extraction
todo_schema = {
    "type": "object",
    "properties": {
        "todos": {
            "type": "array",
            "items": {
                "type": "object",
                "properties": {
                    "text": {"type": "string"},
                    "file": {"type": "string"},
                    "line": {"type": "number"},
                    "author": {"type": "string"},
                    "date": {"type": "string"},
                },
                "required": ["text", "file", "line"],
            },
        },
        "total_count": {"type": "number"},
    },
    "required": ["todos", "total_count"],
}


async def main():
    # Agent uses Grep to find TODOs, Bash to get git blame info
    try:
        async for message in query(
            prompt="Find all TODO comments in this codebase and identify who added them",
            options=ClaudeAgentOptions(
                output_format={"type": "json_schema", "schema": todo_schema}
            ),
        ):
            if (
                isinstance(message, ResultMessage)
                and not message.is_error
                and message.structured_output
            ):
                data = message.structured_output
                print(f"Found {data['total_count']} TODOs")
                for todo in data["todos"]:
                    print(f"{todo['file']}:{todo['line']} - {todo['text']}")
                    if "author" in todo:
                        print(f"  Added by {todo['author']} on {todo['date']}")
    except Exception as error:
        # A single-shot query() raises after yielding an error result, such as
        # error_max_structured_output_retries; see the Error handling section.
        print(f"Session ended with an error: {error}")


asyncio.run(main())
```

## Recognize the StructuredOutput tool call

When you set `outputFormat` in TypeScript or `output_format` in Python, your message stream carries a tool call named `StructuredOutput` that you never defined. Claude Code adds this tool to the session, and the agent calls it to return its answer. The [system init message](/docs/en/agent-sdk/typescript#sdksystemmessage) lists it in the `tools` array, and each call arrives as two blocks:

* A `tool_use` block named `StructuredOutput`, whose input is the object the agent produced for your schema
* A `tool_result` block reading `Structured output provided successfully`

When that object doesn't match your schema, the `tool_result` carries `is_error: true` instead and the agent calls `StructuredOutput` again, so your stream can hold several calls for one query. Read the validated data from `structured_output` on the result message rather than from a `tool_use` block, and see [Error handling](#error-handling) for the result you get when no attempt succeeds.

If your application shows or logs tool calls, skip the ones named `StructuredOutput` so the mechanism doesn't appear as a step the agent chose. A `tool_result` block carries no tool name, only the `tool_use_id` of the call it answers, so match that against the `id` of each call you skipped.

## Error handling

Structured output generation can fail when the agent cannot produce valid JSON matching your schema. This typically happens when the schema is too complex for the task, the task itself is ambiguous, or the agent hits its retry limit trying to fix validation errors. It can also happen without any validation failure: a [model fallback](/docs/en/model-config#automatic-model-fallback) can retract an already-completed output mid-stream, and if no retry replaces it the run ends with the same error. Check the `errors` list on the error result message to tell the two causes apart before debugging your schema.

Check the result message's `subtype`:

| Subtype | Meaning |
| - | - |
| `success` | The run ended without an error subtype |
| `error_max_structured_output_retries` | No valid output remained after multiple attempts (validation failures, or a model-fallback retraction with no successful retry) |

A `success` subtype doesn't by itself mean the run produced an answer. Treat a result as a failure when the result's `is_error` is `true` or `structured_output` is absent:

* **`is_error` on the result is `true`**: for example, the final model request ended in an API error or a refusal. Don't use a `structured_output` value on such a result.
* **`structured_output` is absent**: to find the cause, see [structured_output is None but the result says success](/docs/en/agent-sdk/troubleshooting#structured_output-is-none-but-the-result-says-success)

The example below applies these checks:

```typescript TypeScript theme={null}
import { query } from "@anthropic-ai/claude-agent-sdk";

const contactSchema = {
  type: "object",
  properties: {
    name: { type: "string" },
    email: { type: "string" }
  },
  required: ["name"]
};

try {
  for await (const msg of query({
    prompt: "Extract contact info from the document",
    options: {
      outputFormat: {
        type: "json_schema",
        schema: contactSchema
      }
    }
  })) {
    if (msg.type === "result") {
      if (msg.subtype === "success" && !msg.is_error && msg.structured_output) {
        // Use the validated output
        console.log(msg.structured_output);
      } else if (msg.subtype === "error_max_structured_output_retries") {
        console.error("Could not produce valid output");
      } else {
        console.error("Run ended with an error or without a structured output");
      }
    }
  }
} catch (error) {
  // A single-shot query() throws after yielding an error result. If the
  // failure was an error result, the error subtype branches above have
  // already run; connection or process failures yield no result message.
  console.log(`Session ended with an error: ${error}`);
}
```

```python Python theme={null}
import asyncio
from claude_agent_sdk import query, ClaudeAgentOptions, ResultMessage

contact_schema = {
    "type": "object",
    "properties": {
        "name": {"type": "string"},
        "email": {"type": "string"},
    },
    "required": ["name"],
}


async def main():
    try:
        async for message in query(
            prompt="Extract contact info from the document",
            options=ClaudeAgentOptions(
                output_format={"type": "json_schema", "schema": contact_schema}
            ),
        ):
            if isinstance(message, ResultMessage):
                if (
                    message.subtype == "success"
                    and not message.is_error
                    and message.structured_output
                ):
                    # Use the validated output
                    print(message.structured_output)
                elif message.subtype == "error_max_structured_output_retries":
                    print("Could not produce valid output")
                else:
                    print("Run ended with an error or without a structured output")
    except Exception as error:
        # A single-shot query() raises after yielding an error result. If the
        # failure was an error result, the error subtype branches above have
        # already run; connection or process failures yield no result message.
        print(f"Session ended with an error: {error}")


asyncio.run(main())
```

**Tips for avoiding errors:**

* **Keep schemas focused.** Deeply nested schemas with many required fields are harder to satisfy. Start simple and add complexity as needed.
* **Match schema to task.** If the task might not have all the information your schema requires, make those fields optional.
* **Use clear prompts.** Ambiguous prompts make it harder for the agent to know what output to produce.

## Related resources

* [JSON Schema documentation](https://json-schema.org/): learn JSON Schema syntax for defining complex schemas with nested objects, arrays, enums, and validation constraints
* [API Structured Outputs](https://platform.claude.com/docs/en/build-with-claude/structured-outputs): use structured outputs with the Claude API directly for single-turn requests without tool use
* [Custom tools](/docs/en/agent-sdk/custom-tools): give your agent custom tools to call during execution before returning structured output