# Subagents in the SDK
Source: https://code.claude.com/docs/en/agent-sdk/subagents

Define and invoke subagents to isolate context, run tasks in parallel, and apply specialized instructions in your Claude Agent SDK applications.

Subagents are separate agent instances that your main agent can spawn to handle focused subtasks.
Use them to isolate context, run multiple analyses in parallel, and apply specialized instructions without adding to the main agent's prompt.

## Overview

You can create subagents in three ways:

* **Programmatically**: use the `agents` parameter in your `query()` options. See the [TypeScript](/docs/en/agent-sdk/typescript#agentdefinition) and [Python](/docs/en/agent-sdk/python#agentdefinition) references
* **Filesystem-based**: define agents as markdown files in `.claude/agents/` directories. See [defining subagents as files](/docs/en/sub-agents)
* **Built-in general-purpose**: Claude can invoke the built-in `general-purpose` subagent at any time via the Agent tool without you defining anything

This guide focuses on the programmatic approach, which is recommended for SDK applications.

## Benefits of using subagents

Because subagents are separate agent instances, delegating work to them gives you four benefits:

* **Context isolation**: each subagent runs in its own conversation, which starts fresh unless the subagent is a [fork](/docs/en/sub-agents#fork-the-current-conversation). Either way, intermediate tool calls and results stay inside the subagent; only its final message returns to the parent. A `research-assistant` subagent can explore dozens of files without any of that content accumulating in the main conversation. The parent receives a concise summary, not every file the subagent read. See [What subagents inherit](#what-subagents-inherit) for exactly what's in the subagent's context.
* **Parallelization**: multiple subagents can run concurrently, so independent subtasks finish in the time of the slowest one rather than the sum of all of them. During a code review, you can run `style-checker`, `security-scanner`, and `test-coverage` subagents simultaneously instead of sequentially.
* **Specialized instructions and knowledge**: each subagent can have a tailored system prompt with specific expertise, best practices, and constraints. A `database-migration` subagent can have detailed knowledge about SQL best practices, rollback strategies, and data integrity checks that would be unnecessary noise in the main agent's instructions.
* **Tool restrictions**: subagents can be limited to specific tools, reducing the risk of unintended actions. A `doc-reviewer` subagent might only have access to Read and Grep tools, ensuring it can analyze but never accidentally modify your documentation files.

## Create subagents

### Programmatic definition (recommended)

Define subagents directly in your code using the `agents` parameter. Claude invokes subagents through the `Agent` tool.

Most examples on this page print only the final result. To confirm that Claude delegated to a subagent rather than answering directly, see [Detect subagent invocation](#detect-subagent-invocation).

This example creates two subagents: a code reviewer with read-only access and a test runner that can execute commands.

```python Python theme={null}
import asyncio
from claude_agent_sdk import query, ClaudeAgentOptions, AgentDefinition


async def main():
    async for message in query(
        prompt="Review the authentication module for security issues",
        options=ClaudeAgentOptions(
            # Auto-approve these tools
            allowed_tools=["Read", "Grep", "Glob", "Agent", "Bash(npm test *)"],
            agents={
                "code-reviewer": AgentDefinition(
                    # description tells Claude when to use this subagent
                    description="Expert code review specialist. Use for quality, security, and maintainability reviews.",
                    # prompt defines the subagent's behavior and expertise
                    prompt="""You are a code review specialist with expertise in security, performance, and best practices.

When reviewing code:
- Identify security vulnerabilities
- Check for performance issues
- Verify adherence to coding standards
- Suggest specific improvements

Be thorough but concise in your feedback.""",
                    # tools restricts what the subagent can do (read-only here)
                    tools=["Read", "Grep", "Glob"],
                    # model overrides the default model for this subagent
                    model="sonnet",
                ),
                "test-runner": AgentDefinition(
                    description="Runs and analyzes test suites. Use for test execution and coverage analysis.",
                    prompt="""You are a test execution specialist. Run tests and provide clear analysis of results.

Focus on:
- Running test commands
- Analyzing test output
- Identifying failing tests
- Suggesting fixes for failures""",
                    # Bash access lets this subagent run test commands
                    tools=["Bash", "Read", "Grep"],
                ),
            },
        ),
    ):
        if hasattr(message, "result"):
            print(message.result)


asyncio.run(main())
```

```typescript TypeScript theme={null}
import { query } from "@anthropic-ai/claude-agent-sdk";

for await (const message of query({
  prompt: "Review the authentication module for security issues",
  options: {
    // Auto-approve these tools
    allowedTools: ["Read", "Grep", "Glob", "Agent", "Bash(npm test *)"],
    agents: {
      "code-reviewer": {
        // description tells Claude when to use this subagent
        description:
          "Expert code review specialist. Use for quality, security, and maintainability reviews.",
        // prompt defines the subagent's behavior and expertise
        prompt: `You are a code review specialist with expertise in security, performance, and best practices.

When reviewing code:
- Identify security vulnerabilities
- Check for performance issues
- Verify adherence to coding standards
- Suggest specific improvements

Be thorough but concise in your feedback.`,
        // tools restricts what the subagent can do (read-only here)
        tools: ["Read", "Grep", "Glob"],
        // model overrides the default model for this subagent
        model: "sonnet"
      },
      "test-runner": {
        description:
          "Runs and analyzes test suites. Use for test execution and coverage analysis.",
        prompt: `You are a test execution specialist. Run tests and provide clear analysis of results.

Focus on:
- Running test commands
- Analyzing test output
- Identifying failing tests
- Suggesting fixes for failures`,
        // Bash access lets this subagent run test commands
        tools: ["Bash", "Read", "Grep"]
      }
    }
  }
})) {
  if ("result" in message) console.log(message.result);
}
```

### AgentDefinition configuration

| Field | Type | Required | Description |
| :- | :- | :- | :- |
| `description` | `string` | Yes | Natural language description of when to use this agent |
| `prompt` | `string` | Yes | The agent's system prompt defining its role and behavior |
| `tools` | `string[]` | No | Array of tool names available to this agent; listing one doesn't [pre-approve](/docs/en/agent-sdk/permissions#allow-and-deny-rules) it. If omitted, inherits every [tool available to subagents](/docs/en/sub-agents#available-tools) |
| `disallowedTools` | `string[]` | No | Array of tool names to remove from the agent's tool set. MCP server-level patterns are also accepted: `mcp__server` or `mcp__server__*` removes every tool from that server, and `mcp__*` removes every MCP tool from any server |
| `model` | `string` | No | Model override for this agent. Accepts an alias such as `'fable'`, `'opus'`, `'sonnet'`, `'haiku'`, `'inherit'`, or a full model ID. `'inherit'` uses the model of the agent that spawned this one. When you omit `model`, Claude Code picks the model in the [subagent model order](/docs/en/sub-agents#choose-a-model) |
| `skills` | `string[]` | No | List of skill names to preload into the agent's context at startup. At most the [first 32 distinct names](/docs/en/sub-agents#preload-skills-into-subagents) in the list are preloaded. Unlisted skills remain invocable through the Skill tool |
| `memory` | `'user' \| 'project' \| 'local'` | No | Memory source for this agent |
| `mcpServers` | `(string \| object)[]` | No | MCP servers to add to any that this agent inherits, by name or inline config |
| `initialPrompt` | `string` | No | Auto-submitted as the first user turn when this agent runs as the main thread agent. Ignored when the agent is invoked as a subagent |
| `maxTurns` | `number` | No | Maximum number of agentic turns before the agent stops. When the agent reaches the limit, Claude Code returns its output marked as partial, and you can [resume the agent](#resume-subagents) to continue. The partial marking requires Claude Code v2.1.246 or later |
| `autoCompactWindow` | `number` | No | Lower the [auto-compact window](/docs/en/sub-agents#subagent-auto-compact-window) for this agent when it runs as a subagent, to a token count of `100000` or more. Requires TypeScript Agent SDK v0.3.296 or later. The Python SDK's [`AgentDefinition`](/docs/en/agent-sdk/python#agentdefinition) doesn't have this field |
| `background` | `boolean` | No | Run this agent as a non-blocking background task when invoked |
| `omitClaudeMd` | `boolean` | No | Leave the user, project, and local CLAUDE.md files out of this agent's initial context; managed policy files still load. Ignored when the agent runs as the main thread agent. Requires TypeScript Agent SDK v0.3.271 or later. The Python SDK's [`AgentDefinition`](/docs/en/agent-sdk/python#agentdefinition) doesn't have this field |
| `effort` | `'low' \| 'medium' \| 'high' \| 'xhigh' \| 'max' \| number` | No | Reasoning effort level for this agent |
| `permissionMode` | `PermissionMode` | No | Permission mode for tool execution within this agent. The [subagent inheritance rules](/docs/en/agent-sdk/permissions#available-modes) decide when it applies |

In the Python SDK, multi-word field names such as `disallowedTools` and `mcpServers` keep their camelCase spelling to match the wire format rather than following Python's snake_case convention. See the [`AgentDefinition` reference](/docs/en/agent-sdk/python#agentdefinition) for details.

#### Choose whether Claude waits for subagents

By default, a subagent your main agent spawns [runs in the background](/docs/en/sub-agents#run-subagents-in-foreground-or-background). The Agent tool result has `status: "async_launched"`, and the report arrives in a later turn.

Claude waits when its next action needs the report: the call blocks and returns `status: "completed"`. You can ask Claude to wait in your prompt, or keep an agent in the background in its definition:

* **In your prompt**: ask Claude to wait, such as "run the test-runner agent and wait for it"
* **In the definition**: set `background` to `true` to keep that agent in the background

### Filesystem-based definition (alternative)

You can also define subagents as markdown files in `.claude/agents/` directories. See the [Claude Code subagents documentation](/docs/en/sub-agents) for details on this approach. Programmatically defined agents take precedence over filesystem-based agents with the same name.

> [!NOTE]
>
> When Claude calls the Agent tool without a `subagent_type`, it gets the built-in `general-purpose` subagent, which Claude can spawn even when you define no agents of your own. Setting [`CLAUDE_AGENT_SDK_DISABLE_BUILTIN_AGENTS=1`](/docs/en/env-vars) removes that default, and such a call fails with [`subagent_type is required`](/docs/en/errors#subagent-type-is-required).

## What subagents inherit

A [fork](/docs/en/sub-agents#fork-the-current-conversation) inherits the parent conversation. For any other subagent, include any file paths, error messages, or decisions it needs in the Agent tool's prompt string.

The table below lists what a non-fork subagent's context contains and what it leaves out.

| The subagent receives | The subagent doesn't receive |
| :- | :- |
| Its own system prompt (`AgentDefinition.prompt`) and the Agent tool's prompt | The parent's full conversation history |
| Project CLAUDE.md (loaded via [`settingSources`](/docs/en/agent-sdk/claude-code-features#control-filesystem-settings-with-settingsources)). An agent that sets [`omitClaudeMd`](#agentdefinition-configuration) starts without it | Preloaded skill content, unless listed in `AgentDefinition.skills` |
| Tool definitions (inherited from parent or the subset in `tools`, [filtered for background runs](/docs/en/sub-agents#available-tools)) | The parent's system prompt |
| The main session's extended thinking configuration | |

## Subagent reports

The parent agent receives a subagent's final report, but may summarize it in its own response. To keep the report verbatim in the user-facing response, ask for that in the `prompt` parameter or `systemPrompt` option you pass to the main `query()` call.

In v2.1.210 and later, Claude Code [scans the final report for instruction-shaped patterns](/docs/en/sub-agents#subagent-output-scanning) before the parent reads it.

An API error that ends the subagent early, such as a rate limit, is never delivered as its result. See [API errors in subagents](/docs/en/sub-agents#api-errors-in-subagents) for the foreground and background behavior.

## Invoke subagents

### Automatic invocation

Claude automatically decides when to invoke subagents based on the task and each subagent's `description`. For example, a `performance-optimizer` subagent with the description "Performance optimization specialist for query tuning" fits a prompt about optimizing queries.

Write clear, specific descriptions so Claude can match tasks to the right subagent.

### Explicit invocation

To ask for a specific subagent, mention it by name in your prompt:

```text theme={null}
"Use the code-reviewer agent to check the authentication module"
```

### Forked subagents

A [fork](/docs/en/sub-agents#fork-the-current-conversation) is a subagent that copies the conversation so far instead of starting fresh. From Claude Code v2.1.302, Claude can start forks in your application with nothing configured, by calling the Agent tool with `subagent_type: "fork"`.

To stop Claude from starting forks, add an [`Agent(fork)` deny rule](/docs/en/agent-sdk/permissions#allow-and-deny-rules):

```python Python theme={null}
options = ClaudeAgentOptions(
    # Deny only the fork subagent type; other subagents still run
    disallowed_tools=["Agent(fork)"],
)
```

```typescript TypeScript theme={null}
const options = {
  // Deny only the fork subagent type; other subagents still run
  disallowedTools: ["Agent(fork)"]
};
```

### Dynamic agent configuration

You can create agent definitions dynamically based on runtime conditions. This example creates a security reviewer with different strictness levels, using a more capable model for strict reviews.

```python Python theme={null}
import asyncio
from claude_agent_sdk import query, ClaudeAgentOptions, AgentDefinition


# Factory function that returns an AgentDefinition
# This pattern lets you customize agents based on runtime conditions
def create_security_agent(security_level: str) -> AgentDefinition:
    is_strict = security_level == "strict"
    return AgentDefinition(
        description="Security code reviewer",
        # Customize the prompt based on strictness level
        prompt=f"You are a {'strict' if is_strict else 'balanced'} security reviewer...",
        tools=["Read", "Grep", "Glob"],
        # Key insight: use a more capable model for high-stakes reviews
        model="opus" if is_strict else "sonnet",
    )


async def main():
    # The agent is created at query time, so each request can use different settings
    async for message in query(
        prompt="Review this PR for security issues",
        options=ClaudeAgentOptions(
            allowed_tools=["Read", "Grep", "Glob", "Agent"],
            agents={
                # Call the factory with your desired configuration
                "security-reviewer": create_security_agent("strict")
            },
        ),
    ):
        if hasattr(message, "result"):
            print(message.result)


asyncio.run(main())
```

```typescript TypeScript theme={null}
import { query, type AgentDefinition } from "@anthropic-ai/claude-agent-sdk";

// Factory function that returns an AgentDefinition
// This pattern lets you customize agents based on runtime conditions
function createSecurityAgent(securityLevel: "basic" | "strict"): AgentDefinition {
  const isStrict = securityLevel === "strict";
  return {
    description: "Security code reviewer",
    // Customize the prompt based on strictness level
    prompt: `You are a ${isStrict ? "strict" : "balanced"} security reviewer...`,
    tools: ["Read", "Grep", "Glob"],
    // Key insight: use a more capable model for high-stakes reviews
    model: isStrict ? "opus" : "sonnet"
  };
}

// The agent is created at query time, so each request can use different settings
for await (const message of query({
  prompt: "Review this PR for security issues",
  options: {
    allowedTools: ["Read", "Grep", "Glob", "Agent"],
    agents: {
      // Call the factory with your desired configuration
      "security-reviewer": createSecurityAgent("strict")
    }
  }
})) {
  if ("result" in message) console.log(message.result);
}
```

## Detect subagent invocation

Claude invokes subagents through the Agent tool. To detect when a subagent is invoked, check for `tool_use` blocks where `name` is `"Agent"`.

Messages from within a subagent's context include a `parent_tool_use_id` field. In TypeScript, each assistant and user message a subagent produces also carries [`agent_id`](/docs/en/agent-sdk/typescript#sdkassistantmessage): the `task_id` of that subagent's [task events](/docs/en/agent-sdk/typescript#sdktaskstartedmessage). `agent_id` stays the same when you [resume the subagent](#resume-subagents). `agent_id` requires TypeScript Agent SDK v0.3.292 or later.

> [!NOTE]
>
> The tool appears as `"Agent"` in `tool_use` blocks but as `"Task"` in the `system:init` tools list. Before Claude Code v2.1.63, `tool_use` blocks also named it `"Task"`. To keep detection working across SDK versions, match both values in `block.name`.

The message structure differs between SDKs. In Python, you access content blocks directly via `message.content`. In TypeScript, `SDKAssistantMessage` wraps the Claude API message, so you access content via `message.message.content`.

This example iterates through streamed messages, logging when a subagent is invoked and when subsequent messages originate from within that subagent's execution context. The TypeScript version also logs the `agent_id` of each subagent message that carries one.

```python Python theme={null}
import asyncio
from claude_agent_sdk import query, ClaudeAgentOptions, AgentDefinition, ToolUseBlock


async def main():
    async for message in query(
        prompt="Use the code-reviewer agent to review this codebase",
        options=ClaudeAgentOptions(
            allowed_tools=["Read", "Glob", "Grep", "Agent"],
            agents={
                "code-reviewer": AgentDefinition(
                    description="Expert code reviewer.",
                    prompt="Analyze code quality and suggest improvements.",
                    tools=["Read", "Glob", "Grep"],
                )
            },
        ),
    ):
        # Check for subagent invocation. Match both names: older SDK
        # versions emitted "Task", current versions emit "Agent".
        if hasattr(message, "content") and message.content:
            for block in message.content:
                if isinstance(block, ToolUseBlock) and block.name in (
                    "Task",
                    "Agent",
                ):
                    print(f"Subagent invoked: {block.input.get('subagent_type')}")

        # Check if this message is from within a subagent's context
        if hasattr(message, "parent_tool_use_id") and message.parent_tool_use_id:
            print("  (running inside subagent)")

        if hasattr(message, "result"):
            print(message.result)


asyncio.run(main())
```

```typescript TypeScript theme={null}
import { query } from "@anthropic-ai/claude-agent-sdk";

for await (const message of query({
  prompt: "Use the code-reviewer agent to review this codebase",
  options: {
    allowedTools: ["Read", "Glob", "Grep", "Agent"],
    agents: {
      "code-reviewer": {
        description: "Expert code reviewer.",
        prompt: "Analyze code quality and suggest improvements.",
        tools: ["Read", "Glob", "Grep"]
      }
    }
  }
})) {
  const msg = message as any;

  // Check for subagent invocation. Match both names: older SDK versions
  // emitted "Task", current versions emit "Agent".
  for (const block of msg.message?.content ?? []) {
    if (block.type === "tool_use" && (block.name === "Task" || block.name === "Agent")) {
      console.log(`Subagent invoked: ${block.input.subagent_type}`);
    }
  }

  // Check if this message is from within a subagent's context
  if (msg.parent_tool_use_id) {
    console.log("  (running inside subagent)");
    // On assistant and user messages, agent_id matches the task_id
    // on that subagent's task_started and other task events
    if (msg.agent_id) {
      console.log(`  agent_id: ${msg.agent_id}`);
    }
  }

  if ("result" in message) {
    console.log(message.result);
  }
}
```

## Resume subagents

You can resume a subagent to continue where it left off rather than starting fresh. A resumed subagent retains its full conversation history, including all previous tool calls, results, and reasoning.

### Resume a subagent from your code

When a subagent completes, the Agent tool result includes a text block containing `agentId: <id>`. The built-in [`Explore` and `Plan` agents](/docs/en/sub-agents#built-in-subagents) can leave the ID out of that text, so use a custom agent or `general-purpose` when you need to resume. To resume a subagent programmatically:

1. **Capture the session ID**: extract `session_id` from messages during the first query
2. **Extract the agent ID**: parse `agentId` from the Agent tool result text
3. **Resume the session**: pass `resume: sessionId` in the second query's options, and include the agent ID in your prompt. Each `query()` call starts a new session by default, and you must resume the same session to access the subagent's transcript.

> [!NOTE]
>
> When using a custom agent, pass the same agent definition in the `agents` parameter for both queries.

The example below defines a custom `endpoint-finder` agent. The first query runs it and captures the session ID and agent ID from the Agent tool result, then the second query resumes the session to ask a follow-up question that requires context from the first analysis.

```python Python theme={null}
import asyncio
import re
from claude_agent_sdk import query, ClaudeAgentOptions, AgentDefinition, ToolResultBlock

AGENTS = {
    "endpoint-finder": AgentDefinition(
        description="Locates and catalogs API endpoints in a codebase.",
        prompt="You find and document API endpoints. Report each endpoint's path, method, and handler.",
        tools=["Read", "Grep", "Glob"],
    )
}


def extract_agent_id(block: ToolResultBlock) -> str | None:
    """Extract agentId from an Agent tool result's text content."""
    parts = block.content if isinstance(block.content, list) else [{"text": block.content}]
    for part in parts:
        if match := re.search(r"agentId:\s*([\w-]+)", part.get("text") or ""):
            return match.group(1)
    return None


async def main():
    agent_id = None
    session_id = None

    # First invocation - run the endpoint-finder subagent
    try:
        async for message in query(
            prompt="Use the endpoint-finder agent to find all API endpoints in this codebase",
            options=ClaudeAgentOptions(allowed_tools=["Read", "Grep", "Glob", "Agent"], agents=AGENTS),
        ):
            # Capture session_id from ResultMessage (needed to resume this session)
            if hasattr(message, "session_id"):
                session_id = message.session_id
            # Search tool results for the agentId trailer
            for block in getattr(message, "content", None) or []:
                if isinstance(block, ToolResultBlock):
                    agent_id = extract_agent_id(block) or agent_id
            # Print the final result
            if hasattr(message, "result"):
                print(message.result)
    except Exception as error:
        # A single-shot query() raises after yielding an error result,
        # so session_id and agent_id have already been captured by the loop above.
        print(f"Session ended with an error: {error}")

    # Second invocation - resume and ask follow-up
    if agent_id and session_id:
        async for message in query(
            prompt=f"Resume agent {agent_id} and list the top 3 most complex endpoints",
            options=ClaudeAgentOptions(
                allowed_tools=["Read", "Grep", "Glob", "Agent"], agents=AGENTS, resume=session_id
            ),
        ):
            if hasattr(message, "result"):
                print(message.result)
    else:
        print("No agentId found in the first query, so there is no subagent to resume.")


asyncio.run(main())
```

```typescript TypeScript theme={null}
import { query, type SDKMessage } from "@anthropic-ai/claude-agent-sdk";

const agents = {
  "endpoint-finder": {
    description: "Locates and catalogs API endpoints in a codebase.",
    prompt: "You find and document API endpoints. Report each endpoint's path, method, and handler.",
    tools: ["Read", "Grep", "Glob"]
  }
};

// Stringify content to search for agentId without traversing nested block types
function extractAgentId(message: SDKMessage): string | undefined {
  if (message.type !== "assistant" && message.type !== "user") return undefined;
  const content = JSON.stringify(message.message.content);
  const match = content.match(/agentId:\s*([\w-]+)/);
  return match?.[1];
}

let agentId: string | undefined;
let sessionId: string | undefined;

// First invocation - run the endpoint-finder subagent
try {
  for await (const message of query({
    prompt: "Use the endpoint-finder agent to find all API endpoints in this codebase",
    options: { allowedTools: ["Read", "Grep", "Glob", "Agent"], agents }
  })) {
    // Capture session_id from ResultMessage (needed to resume this session)
    if ("session_id" in message) sessionId = message.session_id;
    // Search message content for the agentId (appears in Agent tool results)
    const extractedId = extractAgentId(message);
    if (extractedId) agentId = extractedId;
    // Print the final result
    if ("result" in message) console.log(message.result);
  }
} catch (error) {
  // A single-shot query() throws after yielding an error result,
  // so sessionId and agentId have already been captured by the loop above.
  console.error(`Session ended with an error: ${error}`);
}

// Second invocation - resume and ask follow-up
if (agentId && sessionId) {
  for await (const message of query({
    prompt: `Resume agent ${agentId} and list the top 3 most complex endpoints`,
    options: { allowedTools: ["Read", "Grep", "Glob", "Agent"], agents, resume: sessionId }
  })) {
    if ("result" in message) console.log(message.result);
  }
} else {
  console.log("No agentId found in the first query, so there is no subagent to resume.");
}
```

Subagent transcripts are stored in separate files and persist independently of the main conversation. See [resume subagents in Claude Code](/docs/en/sub-agents#resume-subagents) for compaction behavior and the `cleanupPeriodDays` cleanup period.

## Tool restrictions

Use the `tools` field to limit what a subagent can do:

* **Omit `tools`**: the subagent gets every [tool available to subagents](/docs/en/sub-agents#available-tools)
* **List tools**: the subagent gets those. With [`memory`](/docs/en/sub-agents#enable-persistent-memory) enabled, it also gets Read, Write, and Edit. For a code reviewer that shouldn't edit files, list `["Read", "Grep", "Glob"]`

This example creates a read-only analysis agent that can examine code but can't modify files or run commands.

```python Python theme={null}
import asyncio
from claude_agent_sdk import query, ClaudeAgentOptions, AgentDefinition


async def main():
    async for message in query(
        prompt="Analyze the architecture of this codebase",
        options=ClaudeAgentOptions(
            allowed_tools=["Read", "Grep", "Glob", "Agent"],
            agents={
                "code-analyzer": AgentDefinition(
                    description="Static code analysis and architecture review",
                    prompt="""You are a code architecture analyst. Analyze code structure,
identify patterns, and suggest improvements without making changes.""",
                    # Read-only tools: no Edit, Write, or Bash access
                    tools=["Read", "Grep", "Glob"],
                )
            },
        ),
    ):
        if hasattr(message, "result"):
            print(message.result)


asyncio.run(main())
```

```typescript TypeScript theme={null}
import { query } from "@anthropic-ai/claude-agent-sdk";

for await (const message of query({
  prompt: "Analyze the architecture of this codebase",
  options: {
    allowedTools: ["Read", "Grep", "Glob", "Agent"],
    agents: {
      "code-analyzer": {
        description: "Static code analysis and architecture review",
        prompt: `You are a code architecture analyst. Analyze code structure,
identify patterns, and suggest improvements without making changes.`,
        // Read-only tools: no Edit, Write, or Bash access
        tools: ["Read", "Grep", "Glob"]
      }
    }
  }
})) {
  if ("result" in message) console.log(message.result);
}
```

### Common tool combinations

| Use case | Tools | Description |
| :- | :- | :- |
| Read-only analysis | `Read`, `Grep`, `Glob` | Can examine code but not modify or execute |
| Test execution | `Bash`, `Read`, `Grep` | Can run commands and analyze output |
| Code modification | `Read`, `Edit`, `Write`, `Grep`, `Glob` | Full read/write access without command execution |
| Full access | All tools | Inherits the tools available to subagents (omit the `tools` field) |

## Cap subagent depth, concurrency, and spend

> [!NOTE]
>
> This section describes TypeScript SDK v0.3.219 and Python SDK v0.2.127 and later, the releases that bundle Claude Code v2.1.219 or later. On earlier releases, some of these limits are missing or default differently, so upgrade before you rely on them to bound a run. The [environment variable reference](/docs/en/env-vars) and [turns and budget](/docs/en/agent-sdk/agent-loop#turns-and-budget) record the Claude Code version that added each variable and the spend cap's subagent enforcement.

Claude decides on its own when to spawn a subagent and how many to spawn. Each subagent makes its own API requests, which count toward the query's `total_cost_usd`, and a subagent can spawn subagents of its own, so one prompt can grow into a tree of agents.

You can cap that growth in three ways: how deeply subagents nest, how many run at once, and how much the whole query spends. Set the depth and concurrency limits as environment variables through the [`env`](/docs/en/agent-sdk/typescript#options) option, and the spend limit as a query option:

| Limit | Set it with | Default | What Claude Code does at the limit |
| :- | :- | :- | :- |
| Depth | [`CLAUDE_CODE_MAX_SUBAGENT_SPAWN_DEPTH`](/docs/en/env-vars) | `3` layers of subagents below your main agent | Stops a subagent at the bottom layer from using the Agent tool to spawn others. See [nested subagents](/docs/en/sub-agents#let-subagents-spawn-their-own-subagents) |
| Concurrency | [`CLAUDE_CODE_MAX_CONCURRENT_SUBAGENTS`](/docs/en/env-vars) | Up to `64` subagents at once | Refuses to spawn another subagent, returning `Concurrent subagent limit reached`. See [defaults and exceptions](/docs/en/sub-agents#concurrent-subagent-limit) |
| Spend | `maxBudgetUsd` in TypeScript, `max_budget_usd` in Python | No limit. Counts the call's own spend, subagent requests included | Refuses to spawn more subagents, returning `Budget limit reached`, and stops background subagents that are still running. A turn that reaches the cap ends with the `error_max_budget_usd` result subtype. For how the caps behave across a session, see [turns and budget](/docs/en/agent-sdk/agent-loop#turns-and-budget) |

The TypeScript SDK replaces the subprocess environment with the `env` option. To keep variables like `PATH`, spread `process.env` into the option. The Python SDK merges the option into the inherited environment.

This example stops subagents from using the Agent tool to spawn others, allows at most five subagents at a time, and stops the query once the estimated spend reaches \$5:

```python Python theme={null}
import asyncio
from claude_agent_sdk import query, ClaudeAgentOptions, ResultMessage


async def main():
    try:
        async for message in query(
            prompt="Audit every service in this repo for unhandled promise rejections",
            options=ClaudeAgentOptions(
                allowed_tools=["Read", "Grep", "Glob", "Agent"],
                # env is merged on top of the inherited environment
                env={
                    "CLAUDE_CODE_MAX_SUBAGENT_SPAWN_DEPTH": "1",
                    "CLAUDE_CODE_MAX_CONCURRENT_SUBAGENTS": "5",
                },
                max_budget_usd=5.0,
            ),
        ):
            if isinstance(message, ResultMessage):
                print(f"{message.subtype}: ${message.total_cost_usd}")
    except Exception as error:
        # A single-shot query() raises after yielding an error result,
        # so the budget-capped result has already been printed above.
        print(f"Session ended with an error: {error}")


asyncio.run(main())
```

```typescript TypeScript theme={null}
import { query } from "@anthropic-ai/claude-agent-sdk";

try {
  for await (const message of query({
    prompt: "Audit every service in this repo for unhandled promise rejections",
    options: {
      allowedTools: ["Read", "Grep", "Glob", "Agent"],
      // env replaces the subprocess environment, so spread process.env to keep PATH
      env: {
        ...process.env,
        CLAUDE_CODE_MAX_SUBAGENT_SPAWN_DEPTH: "1",
        CLAUDE_CODE_MAX_CONCURRENT_SUBAGENTS: "5",
      },
      maxBudgetUsd: 5,
    },
  })) {
    if (message.type === "result") {
      console.log(`${message.subtype}: $${message.total_cost_usd}`);
    }
  }
} catch (error) {
  // A single-shot query() throws after yielding an error result,
  // so the budget-capped result has already been logged above.
  console.error(`Session ended with an error: ${error}`);
}
```

What you see depends on which limit, if any, the query reaches:

* **Under the spend cap**: you see `success` and the estimated cost.
* **When a turn reaches the spend cap**: you see `error_max_budget_usd` with a cost at or above `5`, and then your error handler runs.
* **At the concurrency limit**: you see a `tool_result` block in the message stream carrying `Concurrent subagent limit reached`. Claude receives the same block as the Agent tool's result.

### Run Opus 5 with subagents

Claude Opus 5 delegates to subagents more readily than earlier models, so the [depth, concurrency, and spend limits](#cap-subagent-depth-concurrency-and-spend) matter most on queries that run Opus 5. The [Opus 5 prompting guide](https://platform.claude.com/docs/en/build-with-claude/prompt-engineering/prompting-claude-opus-5#controlling-subagent-spawning) has a delegation instruction you can add to any prompt. Whether Claude Code adds an instruction of its own depends on which [system prompt](/docs/en/agent-sdk/modifying-system-prompts#how-system-prompts-work) you use:

* **`claude_code` preset**: when the model is Opus 5, Claude Code adds a line to its system prompt telling Claude not to call the Agent tool unless it's asked to. The Agent tool stays available.
* **A custom prompt, or no `systemPrompt`**: Claude Code doesn't build its system prompt, so that line is absent. Add the prompting guide's delegation instruction to your own prompt.

Either instruction only steers Claude, so set the limits as well. Claude Code enforces them however Claude decides to delegate.

## Scale up with dynamic workflows

Subagents work well for a few delegated tasks per turn. For runs that coordinate dozens to hundreds of agents, use the `Workflow` tool, which moves the orchestration into a script the runtime executes outside the conversation context. See [dynamic workflows](/docs/en/workflows#when-to-use-a-workflow) for how workflows differ from turn-by-turn subagent delegation.

The `Workflow` tool is available in the TypeScript Agent SDK v0.3.149 and later. Include `Workflow` in `allowedTools` to auto-approve workflow runs. The tool input and output schemas are listed in the [TypeScript reference](/docs/en/agent-sdk/typescript#workflow).

## Troubleshooting

### Claude not delegating to subagents

If Claude completes tasks directly instead of delegating to your subagent:

* **Use explicit prompting**: mention the subagent by name in your prompt, for example "Use the code-reviewer agent to check the authentication module"
* **Write a clear description**: explain exactly when to use the subagent so Claude can match tasks appropriately

### Filesystem-based agents not loading

Claude Code watches `~/.claude/agents/` and `.claude/agents/` and picks up a new or edited agent file within a few seconds, with no restart needed. If a definition never appears, work through these causes:

* **New `agents` directory**: before Claude Code v2.1.329, restart the session if you created the `agents` directory mid-session.
* **Invalid frontmatter or a duplicate `name`**: check the file's YAML, and whether an existing agent already uses the `name`.
* **`--disable-slash-commands`**: sessions started with this flag don't watch these directories and always need a restart to load new files.
* **A file under an added directory**: Claude Code loads `.claude/agents/` from directories added with the `add_dirs` (Python) or `additionalDirectories` (TypeScript) option, or the CLI's `--add-dir` or `/add-dir`, but doesn't watch them, so a new or edited file there needs a session restart.
* **A programmatic agent with the same name**: `agents` passed to `query()` override a filesystem agent with the same name.

For the file format, see [how to write subagent files](/docs/en/sub-agents#write-subagent-files).

## Related documentation

* [Claude Code subagents](/docs/en/sub-agents): subagent documentation including filesystem-based definitions
* [Dynamic workflows](/docs/en/workflows): orchestrate many subagents from a script for jobs too large for one conversation
* [SDK overview](/docs/en/agent-sdk/overview): getting started with the Claude Agent SDK