# Track todos
Source: https://code.claude.com/docs/en/agent-sdk/todo-tracking

Track todos in Agent SDK sessions and render Claude's progress in your application from structured tool calls

Claude Code provides the [task-tracking tools](/docs/en/tools-reference#task-tool-availability) by default only on the models listed under [Model availability](#model-availability). Newer models track multi-step work without a written todo list, so on those you don't need anything on this page for Claude to work through multi-step tasks.

In a session that has the task-tracking tools, Claude keeps a written todo list, updating each item's status as it works. You see each change in the message stream as a structured tool call. Opt a session in only when your application reads those tool calls, whether to log task activity or to render its own progress display.

## Model availability

> [!NOTE]
>
> The following tools are available by default only on Claude Opus 4.7, Claude Sonnet 4.6, Claude Haiku 4.5, and earlier models. On every other model, including model IDs Claude Code doesn't recognize, they aren't available unless you opt in:
>
> * `TodoWrite`
> * `TaskCreate`
> * `TaskGet`
> * `TaskUpdate`
> * `TaskList`
>
> Wherever the tools are available, Claude Code provides the four Task tools, or `TodoWrite` instead when you set `CLAUDE_CODE_ENABLE_TASKS=0`.
>
> &#xA;This default set applies in Claude Code v2.1.268 and later, which the TypeScript Agent SDK bundles from v0.3.268.

On a model that doesn't have the tools by default, unless you opt a session in, you see no `tool_use` blocks for them in the message stream. The Agent SDK applies these defaults through the Claude Code binary that it bundles. If you point `pathToClaudeCodeExecutable` (TypeScript) or `cli_path` (Python) at your own Claude Code install, you get whichever tools that install provides, under its own defaults. To see the exact set in a running session, [check which tools are available](/docs/en/tools-reference#check-which-tools-are-available). To opt a session in, do one of the following:

* Name one of the tools in the [`allowedTools`](/docs/en/agent-sdk/permissions#allow-and-deny-rules) (TypeScript) or `allowed_tools` (Python) option
* List the tools in the `tools` option, which restricts the session's built-in tools to the ones it names. Include the tools you want alongside the other built-in tools you use
* Set `CLAUDE_CODE_ENABLE_TODO_TOOLS=1` in the `env` option, as the examples on this page do. In TypeScript, `env` replaces the subprocess environment, so spread `...process.env` to keep inherited variables. In Python, `env` is merged on top of the inherited environment

## Todo lifecycle

Claude moves each todo through a predictable lifecycle:

1. **Created**: Claude adds the todo as `pending` when it identifies a task
2. **Activated**: Claude sets the todo to `in_progress` when it starts the work
3. **Completed**: Claude marks it completed when the task finishes successfully
4. **Removed**: Claude deletes a todo it no longer needs by setting `status: "deleted"` in a `TaskUpdate` call

## When Claude creates todos

In a [session that has the task-tracking tools](#model-availability), Claude creates todos for most multi-step work, such as:

* **Complex multi-step tasks** requiring three or more distinct actions
* **User-provided task lists** when multiple items are mentioned
* **Longer operations** that benefit from progress tracking
* **Explicit requests** when users ask for todo organization

Claude may skip todos for very short or single-step requests.

## Examples

Before running these examples, install the Claude Agent SDK by following the [quickstart](/docs/en/agent-sdk/quickstart). Every example on this page shares the same permission setup and exit behavior:

* **Permission mode**: the example prompts ask Claude to do real work on a project, so each example sets `permissionMode: "acceptEdits"` (TypeScript) or `permission_mode="acceptEdits"` (Python) to auto-approve the file edits that work produces. See [Permission modes](/docs/en/agent-sdk/permissions#permission-modes) for the alternatives.
* **Turn limit**: each example runs until the agent finishes and yields its final result message. If a session reaches its turn limit first, that result message has the `error_max_turns` subtype. Check `subtype` to detect that ending.
* **Error handling**: these examples use single-shot `query()` calls. After yielding an `error_max_turns` result, `query()` raises an error that includes `Reached maximum number of turns`. Each example wraps its loop in a try block to exit cleanly when that happens. See [Handle the result](/docs/en/agent-sdk/agent-loop#handle-the-result) for the result subtypes.

> [!NOTE]
>
> The task system messages, [`SDKTaskNotificationMessage`](/docs/en/agent-sdk/typescript#sdktasknotificationmessage) (TypeScript) or [`TaskNotificationMessage`](/docs/en/agent-sdk/python#tasknotificationmessage) (Python) among them, report background tasks such as backgrounded commands and subagents. In the message stream, you see todo activity as `tool_use` blocks in the assistant messages.

### Monitor todo changes

The following example watches the assistant stream for `TaskCreate` and `TaskUpdate` `tool_use` blocks and prints a `+` line with each new task's subject and an update line with each status change's task ID and new status. Use this shape when you want a log of task activity rather than a rendered display. The `+` lines don't include the assigned IDs, so this log can't match updates back to their creates. To keep that correlation, capture the IDs as [Display progress in real time](#display-progress-in-real-time) does.

The streamed `tool_use` input is the raw shape the model emitted. Claude Code repairs some close-but-incorrect key names before execution, mapping `id` or `task_id` to `taskId` and `active_form` to `activeForm`, but that repair is not reflected in the stream. Read `TaskUpdate` input fields defensively, as both examples on this page do, rather than assuming the canonical name is always present.

```typescript TypeScript theme={null}
import { query } from "@anthropic-ai/claude-agent-sdk";

try {
  for await (const message of query({
    prompt: "Create a static website with a home page, an about page, and a shared stylesheet, and track progress with todos",
    // Keeps the Task tools on models where Claude Code otherwise doesn't provide them.
    options: { maxTurns: 15, permissionMode: "acceptEdits", env: { ...process.env, CLAUDE_CODE_ENABLE_TODO_TOOLS: "1" } },
  })) {
    if (message.type !== "assistant") continue;
    for (const block of message.message.content) {
      if (block.type !== "tool_use") continue;
      if (block.name === "TaskCreate") {
        const input = block.input as { subject: string };
        console.log(`+ ${input.subject}`);
      } else if (block.name === "TaskUpdate") {
        const input = block.input as {
          taskId?: string;
          id?: string;
          task_id?: string;
          status?: string;
        };
        const taskId = input.taskId ?? input.id ?? input.task_id;
        if (taskId && input.status) console.log(`  ${taskId} -> ${input.status}`);
      }
    }
  }
} catch (error) {
  // A single-shot query() throws after yielding an error result.
  console.log(`Session ended with an error: ${error}`);
}
```

```python Python theme={null}
import asyncio

from claude_agent_sdk import query, ClaudeAgentOptions, AssistantMessage, ToolUseBlock

async def main():
    try:
        async for message in query(
            prompt="Create a static website with a home page, an about page, and a shared stylesheet, and track progress with todos",
            # Keeps the Task tools on models where Claude Code otherwise doesn't provide them.
            options=ClaudeAgentOptions(max_turns=15, permission_mode="acceptEdits", env={"CLAUDE_CODE_ENABLE_TODO_TOOLS": "1"}),
        ):
            if not isinstance(message, AssistantMessage):
                continue
            for block in message.content:
                if not isinstance(block, ToolUseBlock):
                    continue
                if block.name == "TaskCreate":
                    print(f"+ {block.input.get('subject', '')}")
                elif block.name == "TaskUpdate" and block.input.get("status"):
                    task_id = (
                        block.input.get("taskId")
                        or block.input.get("id")
                        or block.input.get("task_id")
                    )
                    if task_id:
                        print(f"  {task_id} -> {block.input['status']}")
    except Exception as error:
        # A single-shot query() raises after yielding an error result.
        print(f"Session ended with an error: {error}")


asyncio.run(main())
```

### Display progress in real time

The following example watches the assistant stream for `TaskCreate` and `TaskUpdate` `tool_use` blocks and keeps a map of tasks keyed by task ID in a `TaskTracker` class, rerendering a progress summary on every change. The summary counts completed and in-progress tasks and shows each active item's `activeForm` label in place of its `subject`. Use this shape when your application maintains a progress display instead of logging each event.

The assigned task ID isn't in the `TaskCreate` input. Claude Code delivers each tool's structured output on the user message that carries its `tool_result` block, in the `tool_use_result` field. For `TaskCreate`, that object is documented for TypeScript as `TaskCreateOutput` under [Tool Output Types](/docs/en/agent-sdk/typescript#tool-output-types), and in Python the field is a plain dict of the same shape. The tracker pairs each `tool_result` block with its `tool_use` call by `tool_use_id` and reads `task.id` from the paired message's `tool_use_result`. Claude can read the list back with `TaskList` and one task's full details with `TaskGet`.

```typescript TypeScript theme={null}
import { query } from "@anthropic-ai/claude-agent-sdk";

type Task = { subject: string; activeForm?: string; status: string };

class TaskTracker {
  private tasks = new Map<string, Task>();
  private pendingCreates = new Map<string, { subject: string; activeForm?: string }>();

  displayProgress() {
    if (this.tasks.size === 0) {
      console.log("\nProgress: no open tasks\n");
      return;
    }

    const items = [...this.tasks.values()];
    const completed = items.filter((t) => t.status === "completed").length;
    const inProgress = items.filter((t) => t.status === "in_progress").length;

    console.log(`\nProgress: ${completed}/${this.tasks.size} completed`);
    console.log(`Currently working on: ${inProgress} task(s)\n`);

    for (const [id, task] of this.tasks) {
      const icon =
        task.status === "completed" ? "✅" : task.status === "in_progress" ? "🔧" : "❌";
      const text = task.status === "in_progress" && task.activeForm ? task.activeForm : task.subject;
      console.log(`${id}. ${icon} ${text}`);
    }
  }

  handleToolUse(block: { id: string; name: string; input: unknown }) {
    if (block.name === "TaskCreate") {
      const input = block.input as { subject: string; activeForm?: string; active_form?: string };
      this.pendingCreates.set(block.id, {
        subject: input.subject,
        activeForm: input.activeForm ?? input.active_form,
      });
    } else if (block.name === "TaskUpdate") {
      const input = block.input as {
        taskId?: string;
        id?: string;
        task_id?: string;
        status?: string;
        activeForm?: string;
        active_form?: string;
      };
      const taskId = input.taskId ?? input.id ?? input.task_id;
      if (!taskId) return;
      if (input.status === "deleted") {
        this.tasks.delete(taskId);
        this.displayProgress();
        return;
      }
      const task = this.tasks.get(taskId);
      if (!task) return;
      if (input.status) task.status = input.status;
      const active = input.activeForm ?? input.active_form;
      if (active) task.activeForm = active;
      this.displayProgress();
    }
  }

  handleToolResult(block: { tool_use_id: string; is_error?: boolean }, result: unknown) {
    const create = this.pendingCreates.get(block.tool_use_id);
    if (!create) return;
    this.pendingCreates.delete(block.tool_use_id);
    if (block.is_error) return;
    // The result's user message carries the tool's structured output as
    // tool_use_result; for TaskCreate that's TaskCreateOutput,
    // { task: { id, subject, description? } }.
    const out = result as { task?: { id: string } };
    if (!out?.task?.id) return;
    this.tasks.set(out.task.id, { ...create, status: "pending" });
    this.displayProgress();
  }

  async trackQuery(prompt: string) {
    try {
      for await (const message of query({
        prompt,
        options: { maxTurns: 20, permissionMode: "acceptEdits", env: { ...process.env, CLAUDE_CODE_ENABLE_TODO_TOOLS: "1" } },
      })) {
        if (message.type === "assistant") {
          for (const block of message.message.content) {
            if (block.type === "tool_use") this.handleToolUse(block);
          }
        }
        if (message.type === "user" && Array.isArray(message.message.content)) {
          for (const block of message.message.content) {
            if (block.type === "tool_result") this.handleToolResult(block, message.tool_use_result);
          }
        }
      }
    } catch (error) {
      // A single-shot query() throws after yielding an error result,
      // such as when the maxTurns limit is hit.
      console.log(`Session ended with an error: ${error}`);
    }
  }
}

// Usage
const tracker = new TaskTracker();
await tracker.trackQuery("Build a complete authentication system with todos");
```

```python Python theme={null}
import asyncio

from claude_agent_sdk import (
    query,
    ClaudeAgentOptions,
    AssistantMessage,
    UserMessage,
    ToolUseBlock,
    ToolResultBlock,
)


class TaskTracker:
    def __init__(self):
        self.tasks: dict[str, dict] = {}
        self.pending_creates: dict[str, dict] = {}

    def display_progress(self):
        if not self.tasks:
            print("\nProgress: no open tasks\n")
            return

        completed = len([t for t in self.tasks.values() if t["status"] == "completed"])
        in_progress = len([t for t in self.tasks.values() if t["status"] == "in_progress"])

        print(f"\nProgress: {completed}/{len(self.tasks)} completed")
        print(f"Currently working on: {in_progress} task(s)\n")

        for task_id, task in self.tasks.items():
            icon = (
                "✅"
                if task["status"] == "completed"
                else "🔧"
                if task["status"] == "in_progress"
                else "❌"
            )
            text = (
                task["activeForm"]
                if task["status"] == "in_progress" and task.get("activeForm")
                else task["subject"]
            )
            print(f"{task_id}. {icon} {text}")

    def handle_tool_use(self, block: ToolUseBlock):
        if block.name == "TaskCreate":
            self.pending_creates[block.id] = {
                "subject": block.input.get("subject", ""),
                "activeForm": block.input.get("activeForm") or block.input.get("active_form"),
            }
        elif block.name == "TaskUpdate":
            task_id = (
                block.input.get("taskId")
                or block.input.get("id")
                or block.input.get("task_id")
            )
            if not task_id:
                return
            if block.input.get("status") == "deleted":
                self.tasks.pop(task_id, None)
                self.display_progress()
                return
            task = self.tasks.get(task_id)
            if not task:
                return
            if block.input.get("status"):
                task["status"] = block.input["status"]
            active = block.input.get("activeForm") or block.input.get("active_form")
            if active:
                task["activeForm"] = active
            self.display_progress()

    def handle_tool_result(self, block: ToolResultBlock, tool_use_result):
        create = self.pending_creates.pop(block.tool_use_id, None)
        if create is None or block.is_error:
            return
        # The result's user message carries the tool's structured output as
        # tool_use_result; for TaskCreate that's
        # {"task": {"id": ..., "subject": ..., "description": ...}}.
        task = (tool_use_result or {}).get("task") or {}
        if not task.get("id"):
            return
        self.tasks[task["id"]] = {**create, "status": "pending"}
        self.display_progress()

    async def track_query(self, prompt: str):
        try:
            async for message in query(
                prompt=prompt,
                options=ClaudeAgentOptions(
                    max_turns=20,
                    permission_mode="acceptEdits",
                    env={"CLAUDE_CODE_ENABLE_TODO_TOOLS": "1"},
                ),
            ):
                if isinstance(message, AssistantMessage):
                    for block in message.content:
                        if isinstance(block, ToolUseBlock):
                            self.handle_tool_use(block)
                if isinstance(message, UserMessage) and isinstance(message.content, list):
                    for block in message.content:
                        if isinstance(block, ToolResultBlock):
                            self.handle_tool_result(block, message.tool_use_result)
        except Exception as error:
            # A single-shot query() raises after yielding an error result,
            # such as when the max_turns limit is hit.
            print(f"Session ended with an error: {error}")


# Usage
async def main():
    tracker = TaskTracker()
    await tracker.track_query("Build a complete authentication system with todos")


asyncio.run(main())
```

## Related documentation

* [Agent SDK reference - TypeScript](/docs/en/agent-sdk/typescript): the options, types, and tool schemas for the TypeScript SDK, including the Task tool input and output types
* [Agent SDK reference - Python](/docs/en/agent-sdk/python): the options, types, and tool documentation for the Python SDK
* [Send messages to a running agent](/docs/en/agent-sdk/streaming-vs-single-mode): use streaming input in place of the single-shot calls these examples use
* [Give Claude custom tools](/docs/en/agent-sdk/custom-tools): define your own tools with the SDK's in-process MCP server