# Scale to many tools with tool search
Source: https://code.claude.com/docs/en/agent-sdk/tool-search

Scale your agent to thousands of tools by discovering and loading only what's needed, on demand.

Tool search enables your agent to work with hundreds or thousands of tools by dynamically discovering and loading them on demand. Instead of loading all tool definitions into the context window upfront, the agent searches your tool catalog and loads only the tools it needs.

This approach solves two challenges as tool libraries scale:

* **Context efficiency:** Tool definitions can consume large portions of the context window (50 tools can use 10-20K tokens), leaving less room for actual work.
* **Tool selection accuracy:** Tool selection accuracy degrades with more than 30-50 tools loaded at once.

## How tool search works

Tool search is on by default, with the exceptions listed in [Configure tool search](#configure-tool-search).

When it is active, tool definitions are withheld from the context window. The agent receives a summary of available tools and searches for relevant ones when the task requires a capability not already loaded. Up to five of the most relevant tools are loaded into context by default, where they stay available for subsequent turns until the SDK compacts the messages where the agent discovered them. After that compaction, the agent searches for those tools again when it next needs them.

Tool search adds one extra round-trip each time Claude searches for tools, but for large tool sets this is offset by smaller context on every turn. With fewer than \~10 tools whose definitions fit comfortably in the context window, loading everything upfront is typically faster.

For details on the underlying API mechanism, see [Tool search in the API](https://platform.claude.com/docs/en/agents-and-tools/tool-use/tool-search-tool).

> [!NOTE]
>
> Tool search isn't supported on Microsoft Foundry [deployments hosted on Azure](https://platform.claude.com/docs/en/build-with-claude/claude-in-microsoft-foundry#hosting-options), which reject it server-side: the SDK detects the rejection and loads tool definitions upfront for that deployment instead. [`ENABLE_TOOL_SEARCH`](#configure-tool-search) can't override this, since the rejection comes from the deployment itself.

## Configure tool search

Tool search is on by default. For models on the SDK's unsupported-model list, the SDK loads tool definitions upfront instead, and no `ENABLE_TOOL_SEARCH` value overrides that. On Google Cloud's Agent Platform, the SDK decides by model generation:

* **Claude Opus 4.5, Sonnet 4.5, Haiku 4.5, and later**: tool search is on by default.
* **Earlier Agent Platform models**: the SDK loads tool definitions upfront, because their serving stacks reject the required beta header. `ENABLE_TOOL_SEARCH` can't override this.

Before Claude Code v2.1.221, the SDK disabled tool search for all models on Google Cloud's Agent Platform unless you set `ENABLE_TOOL_SEARCH`.

> [!NOTE]
>
> Tool search is on by default behind an `ANTHROPIC_BASE_URL` gateway, with nothing to set. If the gateway rejects it, see [Tool search through an LLM gateway](/docs/en/mcp#tool-search-through-a-gateway). Before Claude Code v2.1.304, the SDK disabled tool search behind such a gateway unless `ENABLE_TOOL_SEARCH` was `true`, `auto`, or `auto:N`.

You control whether and when tool definitions are deferred with the `ENABLE_TOOL_SEARCH` environment variable, which takes these values:

| Value | Behavior |
| :- | :- |
| (unset) | Tool search is on, with tool definitions deferred and discovered on demand. Falls back to loading upfront on models earlier than Opus 4 and Sonnet 4, on the [earlier Agent Platform models](#configure-tool-search), and on Microsoft Foundry deployments hosted on Azure. |
| `true` | Tool search is on, with the same fallbacks as (unset). |
| `auto` | Tool search is off, and tool definitions load upfront, until the definitions it can defer reach 10% of the model's context window. Tool search then activates, and can [stay on in the same conversation](/docs/en/mcp#tools-that-stay-deferred-below-the-threshold) even if those definitions later drop below 10%. |
| `auto:N` | Same as `auto` with a custom percentage. `auto:5` activates when those definitions reach 5% of the context window. Lower values activate sooner. |
| `false` | Tool search is off. All tool definitions are loaded into context on every turn. |

Setting [`CLAUDE_CODE_DISABLE_EXPERIMENTAL_BETAS`](/docs/en/env-vars) keeps tool search off. You can't override it by setting `ENABLE_TOOL_SEARCH` yourself. On Claude Code v2.1.227 or later, your organization can keep tool search on under this variable through [managed settings](/docs/en/managed-settings), depending on how you sign in and connect. [Disable pre-release capabilities](/docs/en/llm-gateway-protocol#disable-pre-release-capabilities) covers where the override applies and what the variable strips.

Tool search applies to all registered tools, whether they come from remote MCP servers or [custom SDK MCP servers](/docs/en/agent-sdk/custom-tools). When you use `auto`, the SDK counts every definition that tool search can defer toward one combined threshold: each MCP tool that isn't marked [`alwaysLoad`](/docs/en/mcp#exempt-a-server-from-deferral), from any server, plus the built-in tools that load on demand. The SDK loads core built-in tools such as Bash, Read, and Edit upfront and doesn't count them toward the threshold. A [mod](/docs/en/plugins/mods/reference#tools) in one of your plugins can also defer a tool or load it upfront, which changes that count.

Set the value in the `env` option on `query()`. In TypeScript, `env` replaces the subprocess environment, so spread `...process.env` to keep inherited variables. In Python, `env` is merged on top of the inherited environment. This example connects to a remote MCP server that exposes many tools, pre-approves all of them with a wildcard, and uses `auto:5` so tool search activates when the definitions it can defer reach 5% of the context window:

```typescript TypeScript theme={null}
import { query } from "@anthropic-ai/claude-agent-sdk";

try {
  for await (const message of query({
    prompt: "Find and run the appropriate database query",
    options: {
      mcpServers: {
        "enterprise-tools": {
          // Connect to a remote MCP server
          type: "http",
          url: "https://tools.example.com/mcp"
        }
      },
      allowedTools: ["mcp__enterprise-tools__*"], // Wildcard pre-approves all tools from this server
      env: {
        ...process.env, // env replaces the subprocess environment, so keep inherited variables
        ENABLE_TOOL_SEARCH: "auto:5" // Activate tool search when deferrable definitions reach 5% of context
      }
    }
  })) {
    if (message.type === "result" && message.subtype === "success") {
      console.log(message.result);
    }
  }
} catch (error) {
  // A single-shot query() throws after yielding an error result
  console.log(`Session ended with an error: ${error}`);
}
```

```python Python theme={null}
import asyncio
from claude_agent_sdk import query, ClaudeAgentOptions, ResultMessage


async def main():
    options = ClaudeAgentOptions(
        mcp_servers={
            "enterprise-tools": {
                "type": "http",
                "url": "https://tools.example.com/mcp",
            }
        },
        allowed_tools=[
            "mcp__enterprise-tools__*"
        ],  # Wildcard pre-approves all tools from this server
        env={
            "ENABLE_TOOL_SEARCH": "auto:5"  # Activate tool search when deferrable definitions reach 5% of context
        },
    )

    try:
        async for message in query(
            prompt="Find and run the appropriate database query",
            options=options,
        ):
            if isinstance(message, ResultMessage) and message.subtype == "success":
                print(message.result)
    except Exception as error:
        # A single-shot query() raises after yielding an error result
        print(f"Session ended with an error: {error}")


asyncio.run(main())
```

To run this example, replace `https://tools.example.com/mcp` with the URL of your own MCP server. On success the result text prints to the console.

Because this is a single-shot `query()` call, the SDK raises after yielding an error result, so the example wraps the loop in a try block. To see why a run failed, check the result message's `subtype`, such as `error_during_execution`, inside the loop. For more on result messages, see [Handle the result](/docs/en/agent-sdk/agent-loop#handle-the-result).

## Optimize tool discovery

The search mechanism matches queries against tool names and descriptions. Names like `search_slack_messages` surface for a wider range of requests than `query_slack`. Descriptions with specific keywords ("Search Slack messages by keyword, channel, or date range") match more queries than generic ones ("Query Slack").

You can also add a system prompt section listing available tool categories. This gives the agent context about what kinds of tools are available to search for. Pass the text in the `systemPrompt` option of `query()` in TypeScript, or `system_prompt` in Python. Use the `claude_code` preset with `append`, which adds your text to the preset's prompt instead of replacing it:

```typescript TypeScript theme={null}
options: {
  systemPrompt: {
    type: "preset",
    preset: "claude_code",
    append: "You can search for tools to interact with Slack, GitHub, and Jira."
  }
}
```

```python Python theme={null}
options = ClaudeAgentOptions(
    system_prompt={
        "type": "preset",
        "preset": "claude_code",
        "append": "You can search for tools to interact with Slack, GitHub, and Jira.",
    }
)
```

For the full set of system prompt options, see [Modifying system prompts](/docs/en/agent-sdk/modifying-system-prompts).

## Limits

* **Maximum tools:** 10,000 tools in your catalog
* **Search results:** returns up to five most relevant tools per search by default
* **Model support:** Opus 4, Sonnet 4, Haiku 4.5, and later models, or Opus 4.5, Sonnet 4.5, Haiku 4.5, and later models on Google Cloud's Agent Platform. On earlier models the SDK loads tool definitions upfront, as [Configure tool search](#configure-tool-search) describes.

## Related documentation

* [Tool search in the API](https://platform.claude.com/docs/en/agents-and-tools/tool-use/tool-search-tool): Full API documentation for tool search, including custom implementations
* [Connect MCP servers](/docs/en/agent-sdk/mcp): Connect to external tools via MCP servers
* [Custom tools](/docs/en/agent-sdk/custom-tools): Build your own tools with SDK MCP servers
* [TypeScript SDK reference](/docs/en/agent-sdk/typescript): Full API reference
* [Python SDK reference](/docs/en/agent-sdk/python): Full API reference