# Troubleshoot the Agent SDK
Source: https://code.claude.com/docs/en/agent-sdk/troubleshooting

Fix Agent SDK errors: the Claude Code CLI fails to start or exits, your prompt generator throws, a tool message is too large, or structured output is missing.

This page covers Agent SDK errors in CLI startup, CLI process exit, large tool calls and results, streaming input, and structured outputs. Entries on this page are keyed to the error you see. Each entry names the cause and what to do.

Symptoms tied to a feature, such as a hook not firing or a skill not being used, have a troubleshooting section on that feature's page.

The following table lists symptoms and the section or page that covers each:

| Symptom | Go to |
| :- | :- |
| Skills not found, a skill not being used, `Invalid skill name` error | [Skills troubleshooting](/docs/en/agent-sdk/skills#troubleshooting) |
| MCP server shows `failed` status, tools not being called, a tool missing from an SDK MCP server, connection timeouts, tool output that exceeds the maximum allowed tokens | [MCP troubleshooting](/docs/en/agent-sdk/mcp#troubleshooting) |
| Plugin not loading, plugin skills not appearing | [Plugins troubleshooting](/docs/en/agent-sdk/plugins#troubleshooting) |
| Claude not delegating to subagents, filesystem-based agents not loading | [Subagents troubleshooting](/docs/en/agent-sdk/subagents#troubleshooting) |
| Checkpointing options not recognized, user messages without UUIDs, `No file checkpoint found`, `File rewinding is not enabled`, `ProcessTransport is not ready for writing` | [File checkpointing troubleshooting](/docs/en/agent-sdk/file-checkpointing#troubleshooting) |
| Hook not firing, matcher not filtering as expected, hook timeout, tool blocked unexpectedly, modified input not applied, session hooks not available in Python, subagent permission prompts multiplying, recursive hook loops with subagents, `systemMessage` not appearing in output | [Fix common issues](/docs/en/agent-sdk/hooks#fix-common-issues) on the hooks page |
| An agent that works on your machine fails in a deployed service or container | [Troubleshoot deployment failures](/docs/en/agent-sdk/hosting#troubleshoot-deployment-failures) |
| `Not logged in`, `Invalid API key`, `API Error`, `429`, `There's an issue with the selected model` | [Error reference](/docs/en/errors#find-your-error) |
| `CLINotFoundError`, `CLIConnectionError`, `ProcessError`, `Claude Code process exited with code N`, `Claude Code returned an error result`, `CLIJSONDecodeError`, `structured_output` is `None` | [CLI startup](#cli-startup), [CLI process exit](#cli-process-exit), [Large tool calls and results](#large-tool-calls-and-results), and [Structured outputs](#structured-outputs) on this page |
| `Operation aborted`, `Claude Code process aborted by user`, `Prompt stream failed; closing stdin`, or a Python `query()` loop that stops, with no exception, before all your messages are answered | [Streaming input](#streaming-input) on this page |
| `Image could not be processed` | [Image could not be processed](#image-could-not-be-processed) on this page |
| `option can't be sent to Claude Code` in TypeScript | [`Options`](/docs/en/agent-sdk/typescript#options): fix the option the message names |

## CLI startup

### CLINotFoundError: Claude Code not found

The Python SDK launches the Claude Code CLI as a subprocess. When it can't find a `claude` executable, connecting fails with a `CLINotFoundError`:

```
Claude Code not found at: /your/configured/path
```

The message includes the configured path when you set `ClaudeAgentOptions(cli_path=...)` and it points at a missing file. Without `cli_path`, the SDK searches your `PATH` and common install locations, and the message includes install instructions for your platform.

To fix it:

* Install Claude Code if it isn't installed. See [Install Claude Code](/docs/en/setup#install-claude-code) for the command on your platform.
* If you set `cli_path`, confirm the file exists and is the `claude` executable.
* If you rely on `PATH` resolution, confirm `claude --version` works in the same environment your application runs in. Processes you launch outside your shell, such as from an IDE or a service manager, often run with a different `PATH`.

The TypeScript SDK looks for the CLI in its bundled platform package and the path you set in `pathToClaudeCodeExecutable`. Match the message you see:

* `Native CLI binary for <platform>-<arch> not found`: the bundled platform package is missing, most often because the install skipped optional dependencies. Reinstall `@anthropic-ai/claude-agent-sdk` without skipping optional dependencies, or point `pathToClaudeCodeExecutable` at a [native install](/docs/en/setup#install-claude-code). In a single-file executable built with `bun build --compile`, the same message has a different cause and fix. See [Compile to a single executable](/docs/en/agent-sdk/typescript#compile-to-a-single-executable).
* `Claude Code native binary not found at <path>` or `Claude Code executable not found at <path>. Is options.pathToClaudeCodeExecutable set?`: the file at the resolved path is missing, or the process can't access it. Confirm the file exists at that path and that the process can access it.

### CLIConnectionError: Refusing to execute batch script

On Windows, connecting fails with a `CLIConnectionError` when the CLI path the Python SDK uses is a `.bat` or `.cmd` batch script, including the `claude.cmd` shim that an npm install creates:

```
Refusing to execute batch script 'C:\\Users\\you\\AppData\\Roaming\\npm\\claude.cmd': Windows runs .bat/.cmd files via cmd.exe, which can execute commands injected through CLI arguments, and no reliable escaping for cmd.exe exists. Use a native claude executable instead: install Claude Code natively (irm https://claude.ai/install.ps1 | iex), point ClaudeAgentOptions(cli_path=...) at a claude.exe, or install the claude-agent-sdk wheel for a platform that bundles claude.exe (e.g. Windows x64).
```

The refusal is deliberate security hardening, not a broken install. Windows runs batch scripts by rewriting the spawn into a `cmd.exe /c` invocation, and `cmd.exe` re-parses the whole command line at execution time, so an argument value can execute injected commands.

Most Windows installs never reach this error. The Windows x64 wheel of `claude-agent-sdk` bundles a `claude.exe`, and the SDK prefers the bundled CLI, then any native `claude.exe` it can discover, before falling back to a batch shim. You see the refusal in two cases:

* You set `ClaudeAgentOptions(cli_path=...)` to a `.bat` or `.cmd` file, such as npm's `claude.cmd` shim.
* Your install has no bundled or native `claude.exe`, for example a source install on ARM64 Windows where the only `claude` on your `PATH` is the npm shim.

To fix it, give the SDK a native executable instead of a batch script:

* If you set `ClaudeAgentOptions(cli_path=...)`, point it at a `claude.exe` or remove the option. The SDK skips discovery while `cli_path` is set, so a native install alone can't take effect.
* Install Claude Code natively in PowerShell: `irm https://claude.ai/install.ps1 | iex`
* On x64 Windows, install the `claude-agent-sdk` wheel, which bundles `claude.exe`.

Before `claude-agent-sdk` 0.2.124, the Python SDK spawned batch scripts through `cmd.exe` without this check.

### CLIConnectionError: Failed to start Claude Code

The SDK found a file at the resolved path but couldn't launch it. Python raises these failures as a `CLIConnectionError`. TypeScript rejects the message iteration with an error carrying no SDK class.

This table shows what each message means:

| Message | SDK | What it tells you |
| - | - | - |
| `Failed to start Claude Code: <detail>` | Python | The rest of the message is the operating system's own error |
| `Claude Code executable at <path> exists but failed to launch` | TypeScript | The script at the configured path can't run, or the [`cwd`](/docs/en/agent-sdk/typescript#options) directory doesn't exist |
| `Claude Code native binary at <path> exists but failed to launch` | TypeScript | The binary can't run, with a libc suggestion appended to the message, or the `cwd` directory doesn't exist |
| `Failed to spawn Claude Code process: <detail>` | TypeScript | Any other launch failure |

In both SDKs, the usual cause is a resolved path that points at something that can't run, such as a text file, a directory, or a file without execute permission. Read the native-binary message's libc suggestion as one possible cause.

To fix it in either SDK:

* Confirm the configured path points at the `claude` executable itself and that the file has execute permission.
* In TypeScript, check that the directory you set in the `cwd` option exists.
* If you don't need a custom path, remove `cli_path` in Python or `pathToClaudeCodeExecutable` in TypeScript so the SDK finds a CLI on its own, preferring its bundled copy.
* When the failing binary is the SDK's bundled copy in a container image, reinstall the SDK during the image build so the bundled binary matches the container's platform, or rebuild the image for the architecture it runs on. The usual cause is a binary that doesn't match the container's architecture or libc, or one that lost its execute permission in the image build.

### CLIConnectionError: Not connected

Calling a `ClaudeSDKClient` method in Python before the client has connected, or after it has disconnected, raises a `CLIConnectionError` with this message:

```
Not connected. Call connect() first.
```

Do what the message says. Either call `await client.connect()` before any other client method, or open the client with `async with ClaudeSDKClient() as client:`, which connects on entry.

## CLI process exit

The entries in this section mean the Claude Code process ended while your application was using it. Which error you see depends on the SDK language and on whether the CLI reported an error result before it exited.

### ProcessError: Command failed with exit code

The Python SDK raises a `ProcessError` when the Claude Code process exits with a nonzero code:

```
Command failed with exit code 1 (exit code: 1)
Error output: Check stderr output for details
```

The message states the exit code twice, and the `Error output` line is fixed text rather than your process's error output. The same fixed text fills the exception's `stderr` attribute. The exception's `exit_code` attribute carries the code. To capture what the CLI actually wrote to stderr, pass a `stderr` callback in `ClaudeAgentOptions` and log what it receives.

A bare `ProcessError` means the CLI exited without reporting an error result. When the CLI did report one, the SDK raises [`ResultError`](/docs/en/agent-sdk/python#resulterror) instead, covered in [Claude Code returned an error result](#claude-code-returned-an-error-result). `ResultError` subclasses `ProcessError`, so `except ProcessError` catches both. To handle them differently, put the `except ResultError` clause first.

Before `claude-agent-sdk` 0.2.140, the Python SDK raised error-result exits as a plain `Exception` rather than a `ResultError`.

### Claude Code process exited with code N

IDE wrappers print this message too, and the [error reference](/docs/en/errors#claude-code-process-exited-with-code-n) covers it for VS Code and other launchers. This entry covers what your TypeScript SDK code receives. The SDK surfaces a nonzero CLI exit as a plain `Error` that rejects the `for await` loop over `query()`'s messages. There's no SDK error class to catch, so wrap the loop in `try`/`catch` and match on the message:

```
Claude Code process exited with code 1. stderr: <tail of the CLI's stderr>
```

When the CLI wrote to stderr, the message ends with the tail of it. To capture the full stream, pass a `stderr` callback in the query options. A process killed by a signal reports `Claude Code process terminated by signal <name>` in the same form.

### Claude Code returned an error result

Both SDKs replace the process-exit error with this message when the CLI reported an error result before exiting:

```
Claude Code returned an error result: <the CLI's own error report>
```

The text after the colon is the CLI's report of what went wrong, so start there rather than with the exit itself. Python raises this as a [`ResultError`](/docs/en/agent-sdk/python#resulterror), whose `data` attribute carries the full error result. TypeScript rejects the message loop with a plain `Error` carrying the same message shape.

## Large tool calls and results

### CLIJSONDecodeError: JSON message exceeded maximum buffer size

The Python SDK raises this error when one message from Claude Code is longer than the [`max_buffer_size`](/docs/en/agent-sdk/python#claudeagentoptions) option, which defaults to 1,048,576 characters. The error calls them bytes:

```text theme={null}
Failed to decode JSON: JSON message exceeded maximum buffer size of 1048576 bytes...
```

For example, PDFs, screenshots, and text files can produce messages that reach that limit:

* **PDFs and screenshots**: when Claude reads a whole PDF of about 393 KB or more with the Read tool, the tool result can reach the limit, because it holds the file's base64 twice. A tool result with a screenshot, from Read or an MCP tool, holds the base64 twice too.
* **Text files**: messages from the Edit and Write tools can reach the limit on a file well under 1 MB, depending on how much of the file changes.

To stop the error, set a larger limit in `ClaudeAgentOptions`:

```python theme={null}
options = ClaudeAgentOptions(max_buffer_size=64 * 1024 * 1024)
```

That value is enough for a screenshot, and for a Read of a whole PDF up to Read's 20 MB limit. If the error comes back, for example on an Edit of a very large file, set a higher value.

Any change a tool already made stays in place, and the tool call whose message was too long may have made one. To pick up the work that stopped:

1. If you hold a `ClaudeSDKClient` open, call `disconnect()`. The client receives no more messages after this error, but Claude Code keeps running and can still make changes.
2. Start a new `query()` or `ClaudeSDKClient` with the larger limit, and set `resume` to `data["session_id"]` from the init [`SystemMessage`](/docs/en/agent-sdk/python#systemmessage).

   In an app that serves several users, keep each user's session ID and resume with it, and start a new session for a user whose ID you didn't keep.

   If your app runs one conversation at a time and you didn't keep the ID, set [`continue_conversation=True`](/docs/en/agent-sdk/sessions#continue-resume-and-fork) instead to resume the most recent session in the working directory.

## Streaming input

### Operation aborted

In TypeScript, your `for await` loop over `query()` throws one of these messages as an `AbortError`. Either one means the query was aborted:

```text theme={null}
Operation aborted
Claude Code process aborted by user
```

Check for these causes:

* **Your code aborted the query**: if your code calls `abort()` on the `AbortController` you passed as the [`abortController`](/docs/en/agent-sdk/typescript#options) option, the loop throws one of these errors. If you didn't intend the abort, check where your code calls `abort()`.
* **Your async generator threw**: the error doesn't include your generator's own error message. To see that message, wrap the generator's body in `try`/`catch`, log the caught error, and rethrow it. Then fix the error you logged.

### Prompt stream failed; closing stdin

In Python, when the async generator you passed to the `query()` function raises an exception, your `async for` loop over `query()` ends with no exception. The SDK logs this line at `ERROR` level. If you haven't configured logging, Python prints the line to stderr:

```text theme={null}
Prompt stream failed; closing stdin: <your exception's message>
```

To see the exception's traceback, wrap the generator's body in `try`/`except`. Log the exception with its traceback and raise it again. Then fix the exception you logged.

### Image could not be processed

When an image block in your message has no `source` object, no error reaches your code. Claude receives this text note in place of the image:

```text theme={null}
[Image could not be processed: image block has no source object]
```

Claude answers without the image. Check that each image block has a `source` object, as in [Send a follow-up with an image](/docs/en/agent-sdk/streaming-vs-single-mode#send-a-follow-up-with-an-image).

## Structured outputs

### structured_output is None but the result says success

A result message can end with `subtype: "success"` while `structured_output` is `None` in Python or `undefined` in TypeScript. The run completes, but no validated output exists.

Treat this result as a failure in application code. The [Error handling](/docs/en/agent-sdk/structured-outputs#error-handling) section shows this pattern for both SDKs. Then check for these causes:

* **A request that Claude declined**: to detect this case in your code, check the result message's `stop_reason` for `"refusal"`. For what to try next, see [Usage Policy refusal](/docs/en/errors#usage-policy-refusal).
* **A schema no output can satisfy**: for example, a string whose `minLength` is greater than its `maxLength`. If `structured_output` is missing repeatedly with a schema you believe is correct, look for constraints that contradict each other. If you find none, simplify the schema until outputs validate, then reintroduce your constraints one at a time.

## Report a new issue

If your error isn't covered here, check the open issues or file a new one in the SDK repositories: [claude-agent-sdk-typescript](https://github.com/anthropics/claude-agent-sdk-typescript/issues) or [claude-agent-sdk-python](https://github.com/anthropics/claude-agent-sdk-python/issues). Include the full error text and your SDK version.