# Agent SDK reference - TypeScript
Source: https://code.claude.com/docs/en/agent-sdk/typescript

Complete API reference for the TypeScript Agent SDK, including all functions, types, and interfaces.

## Installation

```bash theme={null}
npm install @anthropic-ai/claude-agent-sdk
```

> [!NOTE]
>
> The SDK bundles a native Claude Code binary for your platform as an optional dependency such as `@anthropic-ai/claude-agent-sdk-darwin-arm64`. Most installs need no separate Claude Code install. The SDK version tracks the bundled Claude Code version. SDK v0.3.191 bundles Claude Code v2.1.191, so a feature on this page that requires a Claude Code version needs the SDK release with the same patch number or later. If your package manager skips optional dependencies, the SDK throws `Native CLI binary for <platform>-<arch> not found`; set [`pathToClaudeCodeExecutable`](#options) to a separately installed `claude` binary instead.
>
> If your package manager doesn't apply npm's `libc` field, as Yarn 1.x doesn't, you get both the glibc and musl platform packages on Linux, roughly doubling the install size. On Agent SDK v0.2.141 or later, the SDK still launches the correct variant. To reclaim the space in a container image, delete the platform package that doesn't match the libc where your app runs; for a glibc runtime on x64, that's `rm -rf node_modules/@anthropic-ai/claude-agent-sdk-linux-x64-musl`. On a development machine the deletion is temporary, since Yarn reinstalls the package on the next dependency change.

### Compile to a single executable

When you compile your application into a single-file executable with `bun build --compile`, the SDK cannot resolve the bundled CLI binary at runtime. `require.resolve` does not work inside the compiled executable's `$bunfs` virtual filesystem, so the SDK throws `Native CLI binary for <platform>-<arch> not found`.

To work around this, embed the platform binary as a file asset, extract it to a real path at startup with `extractFromBunfs()`, and pass that path to [`pathToClaudeCodeExecutable`](#options).

The example below builds for macOS on Apple Silicon:

```typescript theme={null}
import binPath from "@anthropic-ai/claude-agent-sdk-darwin-arm64/claude" with { type: "file" };
import { extractFromBunfs } from "@anthropic-ai/claude-agent-sdk/extract";
import { query } from "@anthropic-ai/claude-agent-sdk";

const cliPath = extractFromBunfs(binPath);

for await (const message of query({
  prompt: "Hello",
  options: { pathToClaudeCodeExecutable: cliPath },
})) {
  console.log(message);
}
```

`extractFromBunfs()` copies the embedded binary out of the compiled executable's virtual filesystem to a per-user temp directory and returns the real path. Outside a compiled executable it returns the input path unchanged, so the same code runs in development without modification.

Each compiled executable embeds a single platform's binary. Match the platform package in the import to your `--target`:

* To cross-compile, install the non-matching platform package, for example `npm install @anthropic-ai/claude-agent-sdk-linux-x64 --force`.
* On Windows, the binary subpath is `claude.exe`, for example `@anthropic-ai/claude-agent-sdk-win32-x64/claude.exe`.

### Import the `/core` entry when you bundle the Agent SDK

If your application bundles the Agent SDK together with its own dependencies, import from `@anthropic-ai/claude-agent-sdk/core` instead of the package root. The `/core` entry requires TypeScript Agent SDK v0.3.282 or later, and its types require TypeScript 5.0 or later.

You can import the following exports from `/core`:

* The same `query()`, `startup()`, `tool()`, `createSdkMcpServer()`, `resolveSettings()`, and `matchDeniedModels()` functions as the root entry
* The alpha [`prewarm()`](#prewarm) function, in Agent SDK v0.3.314 or later
* The [`getSessionInfo()`](#getsessioninfo) function, in Agent SDK v0.3.326 or later
* The [alpha functions for session forks, Remote Control, and usage stats](#alpha-fork-remote-control-and-usage-functions), in Agent SDK v0.3.354 or later
* The functions that rename, tag, archive, and delete sessions
* The `AbortError` class, the runtime constants, and every type

Use the root entry instead if you need an export that `/core` excludes, such as the `getSessionMessages()` function or the `InMemorySessionStore` class.

The root entry inlines its own copies of `zod` and `@modelcontextprotocol/sdk`. The `/core` entry imports them from your `node_modules` at the ranges the Agent SDK's `peerDependencies` declare, so a bundle that already includes them doesn't carry a second copy. Import from either the root or `/core` in a given process, not both: they are separate bundles, and loading both gives you two copies of the Agent SDK's classes and state.

## Functions

### `query()`

The primary function for interacting with Claude Code. Creates an async generator that streams messages as they arrive.

```typescript theme={null}
function query({
  prompt,
  options
}: {
  prompt: string | AsyncIterable<SDKUserMessage>;
  options?: Options;
}): Query;
```

#### Parameters

| Parameter | Type | Description |
| :- | :- | :- |
| `prompt` | `string \| AsyncIterable<`[`SDKUserMessage`](#sdkusermessage)`>` | The input prompt as a string or async iterable for streaming mode |
| `options` | [`Options`](#options) | Optional configuration object (see Options type below) |

#### Returns

Returns a [`Query`](#query-object) object that extends `AsyncGenerator<`[`SDKMessage`](#sdkmessage)`, void>` with additional methods.

### `startup()`

Pre-warms the CLI subprocess by spawning it and completing the initialize handshake before a prompt is available. The returned [`WarmQuery`](#warmquery) handle accepts a prompt later and writes it to an already-ready process, so the first `query()` call resolves without paying subprocess spawn and initialization cost inline. If you don't know the session's working directory yet, use [`prewarm()`](#prewarm) instead.

```typescript theme={null}
function startup(params?: {
  options?: Options;
  initializeTimeoutMs?: number;
}): Promise<WarmQuery>;
```

#### Parameters

| Parameter | Type | Description |
| :- | :- | :- |
| `options` | [`Options`](#options) | Optional configuration object. Same as the `options` parameter to `query()` |
| `initializeTimeoutMs` | `number` | Maximum time in milliseconds to wait for subprocess initialization. Defaults to `60000`. If initialization does not complete in time, the promise rejects with a timeout error |

Slow [SessionStart](/docs/en/hooks#sessionstart) and [Setup](/docs/en/hooks#setup) [command hooks](/docs/en/hooks#command-hook-fields) get extra time only when `initializeTimeoutMs` is unset:

* **If you leave it unset:** time these hooks spend running doesn't count toward the 60-second default, up to 10 minutes in total, so initialization can take 11 minutes at most.
* **If you set a value, including `60000`:** that value is the limit, even while a hook is running.

The extra time requires TypeScript Agent SDK v0.3.304 or later.

#### Returns

Returns a `Promise<`[`WarmQuery`](#warmquery)`>` that resolves once the subprocess has spawned and completed its initialize handshake. If the promise rejects, check the error for an untyped `startupFailureReason` property holding a [`startup_failure_reason`](#startup_failure_reason) value. `startupFailureReason` requires Agent SDK v0.3.312 or later.

Of the [`hook_progress`](#sdkhookprogressmessage) messages a `SessionStart` or `Setup` hook emits before the handshake completes, you get only the newest, which carries all of the hook's output so far. `startup()` holds that message, the hook's [`hook_started`](#sdkhookstartedmessage) message, and anything else the subprocess emits before the handshake completes. The held messages reach you once you call `.query()` on the `WarmQuery` and iterate the result.

#### Example

Call `startup()` early, for example on application boot, then call `.query()` on the returned handle once a prompt is ready. This moves subprocess spawn and initialization out of the critical path.

```typescript theme={null}
import { startup } from "@anthropic-ai/claude-agent-sdk";

// Pay startup cost upfront
const warm = await startup({ options: { maxTurns: 3 } });

// Later, when a prompt is ready, this is immediate
for await (const message of warm.query("What files are here?")) {
  console.log(message);
}
```

### `prewarm()`

*Alpha.* Starts a Claude Code process as a spare before you know which session it will serve, so you can bind it to a session later with [`claim()`](#spareprocess). Requires TypeScript Agent SDK v0.3.282 or later.

Use `prewarm()` when your application boots before the user picks a folder. If the user can pick a folder you don't trust, see [Working directories you don't trust](/docs/en/agent-sdk/secure-deployment#working-directories-you-dont-trust).

```typescript theme={null}
function prewarm(params?: {
  options?: Options;
  initializeTimeoutMs?: number;
}): Promise<SpareProcess>;
```

#### Parameters

| Parameter | Type | Description |
| :- | :- | :- |
| `options` | [`Options`](#options) | Optional configuration object, the same type that `startup()` takes |
| `initializeTimeoutMs` | `number` | Maximum time in milliseconds to wait for the spare's initialization. Defaults to `60000`. If initialization doesn't complete in time, the promise rejects with a timeout error |

#### Returns

Returns a `Promise<`[`SpareProcess`](#spareprocess)`>` that resolves once the spare is ready to claim.

The promise rejects if you ask for `resume`, `continue`, or `forkSession` in `options`, because a spare has no session yet.

#### How a spare works

* **Where a spare waits:** in a private temporary directory under your Claude Code config directory, or in `options.cwd` if you set it in `prewarm()`.
* **If your [`spawnClaudeCodeProcess`](#options) runs Claude Code on another machine or in a container:** pass `prewarm()` an `options.cwd` that exists there, because the default temporary directory is created on your machine.
* **Memory:** each spare uses roughly 230 to 260 MB while it waits.
* **What doesn't happen until you call `claim()`:**
  * Moving to the working directory you pass to `claim()`
  * Running SessionStart hooks
  * Starting stdio MCP servers
  * Loading CLAUDE.md and git context
* **What a claim can't change:** options such as `mcpServers`, `hooks`, `canUseTool`, `settingSources`, and `plugins` keep their values from `prewarm()`. [`SpareProcess`](#spareprocess) lists what a claim can set.
* **If sessions need different values for these:** keep a separate spare for each set of values.

#### Example

Prewarm on application boot, then claim the spare when the user starts a session:

```typescript theme={null}
import { prewarm } from "@anthropic-ai/claude-agent-sdk";

// On application boot, before the session's folder is known
const spare = await prewarm({ options: { maxTurns: 3 } });

// Later, when the user starts a session in a folder
const claimedQuery = spare.claim({
  prompt: "What files are here?",
  options: { cwd: "/path/to/project" },
});

spare.claimed.catch((error: Error) => {
  // Unless the message starts with "option_not_applied", the prompt didn't run:
  // start this session with query() instead
  console.error("Claim failed:", error.message);
});

try {
  for await (const message of claimedQuery) {
    console.log(message);
  }
} catch (error) {
  // After a refused claim, the claimed query throws once it has yielded the error result
  console.error(`Session ended with an error: ${error}`);
}
```

### `tool()`

Creates a type-safe MCP tool definition for use with SDK MCP servers.

```typescript theme={null}
function tool<Schema extends AnyZodRawShape>(
  name: string,
  description: string,
  inputSchema: Schema,
  handler: (args: InferShape<Schema>, extra: unknown) => Promise<CallToolResult>,
  extras?: { annotations?: ToolAnnotations; searchHint?: string; alwaysLoad?: boolean }
): SdkMcpToolDefinition<Schema>;
```

#### Parameters

| Parameter | Type | Description |
| :- | :- | :- |
| `name` | `string` | The name of the tool |
| `description` | `string` | A description of what the tool does |
| `inputSchema` | `Schema extends AnyZodRawShape` | Zod schema defining the tool's input parameters (supports both Zod 3 and Zod 4) |
| `handler` | `(args, extra) => Promise<`[`CallToolResult`](#calltoolresult)`>` | Async function that executes the tool logic |
| `extras` | `{ annotations?: `[`ToolAnnotations`](#toolannotations)`; searchHint?: string; alwaysLoad?: boolean }` | Optional extras. `annotations` provides MCP behavioral hints to clients. `searchHint` is a one-line capability phrase shown in the deferred-tool list when [tool search](/docs/en/agent-sdk/tool-search) is active. `alwaysLoad: true` keeps this tool's full schema in the initial prompt instead of deferring it |

#### `ToolAnnotations`

Defined in `@modelcontextprotocol/sdk/types.js`. All fields are optional hints; clients should not rely on them for security decisions.

| Field | Type | Default | Description |
| :- | :- | :- | :- |
| `title` | `string` | `undefined` | Human-readable title for the tool |
| `readOnlyHint` | `boolean` | `false` | If `true`, the tool does not modify its environment |
| `destructiveHint` | `boolean` | `true` | If `true`, the tool may perform destructive updates. Set `destructiveHint: true` explicitly on any tool you mark [`always_ask`](#mcpservertoolpolicy), or the auto mode classifier can approve that tool's calls in place of your `canUseTool` callback. Leaving `destructiveHint` unset isn't enough, because Claude Code treats an unset `destructiveHint` as `false` when it handles `always_ask` calls, although the MCP specification's default is `true` |
| `idempotentHint` | `boolean` | `false` | If `true`, repeated calls with the same arguments have no additional effect (only meaningful when `readOnlyHint` is `false`) |
| `openWorldHint` | `boolean` | `true` | If `true`, the tool interacts with external entities (for example, web search). If `false`, the tool's domain is closed (for example, a memory tool) |

```typescript theme={null}
import { tool } from "@anthropic-ai/claude-agent-sdk";
import { z } from "zod";

const searchTool = tool(
  "search",
  "Search the web",
  { query: z.string() },
  async ({ query }) => {
    return { content: [{ type: "text", text: `Results for: ${query}` }] };
  },
  { annotations: { readOnlyHint: true, openWorldHint: true } }
);
```

### `createSdkMcpServer()`

Creates an MCP server instance that runs in the same process as your application.

```typescript theme={null}
function createSdkMcpServer(options: {
  name: string;
  version?: string;
  instructions?: string;
  tools?: Array<SdkMcpToolDefinition<any>>;
  alwaysLoad?: boolean;
  timeout?: number;
}): McpSdkServerConfigWithInstance;
```

#### Parameters

| Parameter | Type | Description |
| :- | :- | :- |
| `options.name` | `string` | The name of the MCP server |
| `options.version` | `string` | Optional version string |
| `options.instructions` | `string` | Optional server instructions, returned from `initialize` and surfaced to the model as an MCP instructions block |
| `options.tools` | `Array<SdkMcpToolDefinition>` | Array of tool definitions created with [`tool()`](#tool) |
| `options.alwaysLoad` | `boolean` | When `true`, this server's tools stay in the initial prompt instead of being deferred behind [tool search](/docs/en/agent-sdk/tool-search). Combines with per-tool `alwaysLoad` in [`tool()`](#tool) |
| `options.timeout` | `number` | Timeout in milliseconds for this server's tool calls. Claude Code applies it to this server in place of [`MCP_TOOL_TIMEOUT`](/docs/en/env-vars). Pass a whole number of at least 1000. Claude Code ignores other values. Requires TypeScript Agent SDK v0.3.248 or later |

### `listSessions()`

Discovers and lists past sessions with light metadata. Filter by project directory or list sessions across all projects.

```typescript theme={null}
function listSessions(options?: ListSessionsOptions): Promise<SDKSessionInfo[]>;
```

#### Parameters

| Parameter | Type | Default | Description |
| :- | :- | :- | :- |
| `options.dir` | `string` | `undefined` | Directory to list sessions for. When omitted, returns sessions across all projects |
| `options.limit` | `number` | `undefined` | Maximum number of sessions to return |
| `options.includeWorktrees` | `boolean` | `true` | When `dir` is inside a git repository, include sessions from all worktree paths |

#### Return type: `SDKSessionInfo`

| Property | Type | Description |
| :- | :- | :- |
| `sessionId` | `string` | Unique session identifier (UUID) |
| `summary` | `string` | Display title: custom title, most recent prompt, auto-generated summary, or first prompt |
| `lastModified` | `number` | Last modified time in milliseconds since epoch |
| `fileSize` | `number \| undefined` | Session file size in bytes. Only populated for local JSONL storage |
| `customTitle` | `string \| undefined` | The session's custom title when one is set, for example with `--name`, `/rename`, a hook's `sessionTitle` output, or [`renameSession()`](#renamesession). Otherwise the AI-generated session title, if the session has one |
| `firstPrompt` | `string \| undefined` | First meaningful user prompt in the session |
| `gitBranch` | `string \| undefined` | Git branch at the end of the session |
| `cwd` | `string \| undefined` | Working directory for the session |
| `tag` | `string \| undefined` | User-set session tag (see [`tagSession()`](#tagsession)) |
| `createdAt` | `number \| undefined` | Creation time in milliseconds since epoch, from the first entry's timestamp |

#### Example

Print the 10 most recent sessions for a project. Results are sorted by `lastModified` descending, so the first item is the newest. Omit `dir` to search across all projects.

```typescript theme={null}
import { listSessions } from "@anthropic-ai/claude-agent-sdk";

const sessions = await listSessions({ dir: "/path/to/project", limit: 10 });

for (const session of sessions) {
  console.log(`${session.summary} (${session.sessionId})`);
}
```

### `getSessionMessages()`

Reads user and assistant messages from a past session transcript.

```typescript theme={null}
function getSessionMessages(
  sessionId: string,
  options?: GetSessionMessagesOptions
): Promise<SessionMessage[]>;
```

#### Parameters

| Parameter | Type | Default | Description |
| :- | :- | :- | :- |
| `sessionId` | `string` | required | Session UUID to read (see `listSessions()`) |
| `options.dir` | `string` | `undefined` | Project directory to find the session in. When omitted, searches all projects |
| `options.limit` | `number` | `undefined` | Maximum number of messages to return |
| `options.offset` | `number` | `undefined` | Number of messages to skip from the start |
| `options.includeSystemMessages` | `boolean` | `false` | When `true`, also return system messages such as compact boundaries alongside user and assistant messages |

#### Return type: `SessionMessage`

| Property | Type | Description |
| :- | :- | :- |
| `type` | `"user" \| "assistant" \| "system"` | Message role. `"system"` appears only when `options.includeSystemMessages` is `true` |
| `uuid` | `string` | Unique message identifier |
| `session_id` | `string` | Session this message belongs to |
| `message` | `unknown` | Raw message payload from the transcript |
| `parent_tool_use_id` | `string \| null` | For subagent messages, the `tool_use_id` of the `Agent` or `Skill` tool call that started the subagent. `null` for main-session messages and older sessions |
| `parent_agent_id` | `string \| null` | For messages from a [nested subagent](/docs/en/sub-agents#let-subagents-spawn-their-own-subagents), the `agentId` of the subagent that spawned it. `null` for main-session messages, messages from top-level subagents, and older sessions. Requires Claude Code v2.1.202 or later |

#### Example

```typescript theme={null}
import { listSessions, getSessionMessages } from "@anthropic-ai/claude-agent-sdk";

const [latest] = await listSessions({ dir: "/path/to/project", limit: 1 });

if (latest) {
  const messages = await getSessionMessages(latest.sessionId, {
    dir: "/path/to/project",
    limit: 20
  });

  for (const msg of messages) {
    console.log(`[${msg.type}] ${msg.uuid}`);
  }
}
```

### `getSessionInfo()`

Reads metadata for a single session by ID without scanning the full project directory.

```typescript theme={null}
function getSessionInfo(
  sessionId: string,
  options?: GetSessionInfoOptions
): Promise<SDKSessionInfo | undefined>;
```

#### Parameters

| Parameter | Type | Default | Description |
| :- | :- | :- | :- |
| `sessionId` | `string` | required | UUID of the session to look up |
| `options.dir` | `string` | `undefined` | Project directory path. When omitted, searches all project directories |

Returns [`SDKSessionInfo`](#return-type-sdksessioninfo), or `undefined` if the session is not found.

### `renameSession()`

Renames a session by appending a custom-title entry. Repeated calls are safe; the most recent title wins.

```typescript theme={null}
function renameSession(
  sessionId: string,
  title: string,
  options?: SessionMutationOptions
): Promise<void>;
```

#### Parameters

| Parameter | Type | Default | Description |
| :- | :- | :- | :- |
| `sessionId` | `string` | required | UUID of the session to rename |
| `title` | `string` | required | New title. Must be non-empty after trimming whitespace |
| `options.dir` | `string` | `undefined` | Project directory path. When omitted, searches all project directories |

### `tagSession()`

Tags a session. Pass `null` to clear the tag. Repeated calls are safe; the most recent tag wins.

```typescript theme={null}
function tagSession(
  sessionId: string,
  tag: string | null,
  options?: SessionMutationOptions
): Promise<void>;
```

#### Parameters

| Parameter | Type | Default | Description |
| :- | :- | :- | :- |
| `sessionId` | `string` | required | UUID of the session to tag |
| `tag` | `string \| null` | required | Tag string, or `null` to clear |
| `options.dir` | `string` | `undefined` | Project directory path. When omitted, searches all project directories |

### `forkSession()`

Copies a session's transcript into a new session so you can take the conversation in another direction while the original stays unchanged. To branch from an earlier point in the conversation, pass `upToMessageId`.

```typescript theme={null}
function forkSession(
  sessionId: string,
  options?: ForkSessionOptions
): Promise<ForkSessionResult>;
```

#### Parameters

| Parameter | Type | Default | Description |
| :- | :- | :- | :- |
| `sessionId` | `string` | required | UUID of the session to fork |
| `options.dir` | `string` | `undefined` | Project directory path. When omitted, searches all project directories |
| `options.upToMessageId` | `string` | `undefined` | Copy the transcript up to and including the message with this `uuid`: a value from [`getSessionMessages()`](#getsessionmessages), or a `uuid` you set on a streamed [`SDKUserMessage`](#sdkusermessage). When omitted, copies the whole transcript |
| `options.title` | `string` | `undefined` | Title for the fork. When omitted, the SDK derives one from the original session, followed by `(fork)` |

Returns `{ sessionId }`, the new session's UUID. Pass it as [`resume`](#options) to continue the fork. The fork doesn't include the original session's [file checkpoints](/docs/en/agent-sdk/file-checkpointing), so you can't rewind it to a checkpoint captured before the fork.

`forkSession()` throws when:

* `sessionId` is not a UUID
* the session cannot be found, or has no messages
* `upToMessageId` matches no message in the transcript

### `resolveSettings()`

Resolves the effective Claude Code settings for a given directory using the same merge engine as the CLI, without spawning the Claude CLI. Use it to inspect what configuration a `query()` call would see before invoking one.

> [!NOTE]
>
> This function is alpha and its API may change before stabilization.

The snapshot differs from what a live `query()` session applies:

* **`policyHelper`**: `resolveSettings()` reads MDM sources, including macOS plist and Windows HKLM/HKCU, but doesn't execute the admin-configured `policyHelper` subprocess.
* **Server-managed settings**: `resolveSettings()` doesn't fetch [server-managed settings](/docs/en/server-managed-settings#fetch-and-caching-behavior). Pass them as `options.serverManagedSettings` to include them.
* **`defaultMode`**: the snapshot returns `permissions.defaultMode` as-is from every tier, so it can include the `'auto'` and `'bypassPermissions'` values from project and local settings, which [a live session ignores](/docs/en/permission-modes#which-mode-a-session-starts-in).

```typescript theme={null}
function resolveSettings(
  options?: ResolveSettingsOptions
): Promise<ResolvedSettings>;
```

#### Parameters

`resolveSettings()` accepts a single options object. All fields are optional.

| Parameter | Type | Default | Description |
| :- | :- | :- | :- |
| `options.cwd` | `string` | `process.cwd()` | Directory to resolve project and local settings relative to |
| `options.settingSources` | [`SettingSource`](#settingsource)`[]` | All sources | Which filesystem sources to load. Pass `[]` to skip user, project, and local settings. [Endpoint-managed policy](/docs/en/managed-settings#delivery-mechanisms) loads independently of this option |
| `options.managedSettings` | `Settings` | `undefined` | Policy-tier settings supplied by the embedding host. Follows the same rules as [`managedSettings` in `Options`](#options), except that `resolveSettings()` doesn't execute a configured [`policyHelper`](/docs/en/settings-reference#policyhelper), so the snapshot can include settings that a live session drops |
| `options.serverManagedSettings` | `Settings` | `undefined` | Server-managed settings payload from `/api/claude_code/settings`. Non-restrictive keys pass through unfiltered |
| `options.readRegistryPolicy` | `() => { hklm: string \| null; hkcu: string \| null } \| undefined` | `undefined` | On native Windows, a synchronous function that returns the string in the [policy registry value](/docs/en/managed-settings#delivery-mechanisms) named `Settings` from each hive, so the SDK doesn't start `reg.exe`. Return `null` for a hive with no value. If the function returns `undefined` or throws, the SDK starts `reg.exe`. Requires Agent SDK v0.3.345 or later |

#### Return type: `ResolvedSettings`

`resolveSettings()` returns an object describing the merged settings and the source that contributed each key.

| Property | Type | Description |
| :- | :- | :- |
| `effective` | `Settings` | Merged settings after applying all enabled sources in precedence order |
| `provenance` | `Partial<Record<keyof Settings, ProvenanceEntry>>` | For each top-level key in `effective`, which source supplied the value |
| `sources` | `Array<{ source, settings, path?, policyOrigin? }>` | Per-source raw settings, ordered from lowest to highest precedence |

#### Example

The example below resolves settings for a project directory and prints the source that controls the cleanup period. On a machine where no settings file sets `cleanupPeriodDays`, both printed lines show `undefined` for the value, which is the expected output rather than an error.

```typescript theme={null}
import { resolveSettings } from "@anthropic-ai/claude-agent-sdk";

const { effective, provenance } = await resolveSettings({
  cwd: "/path/to/project",
  settingSources: ["user", "project", "local"],
});

console.log(`Cleanup period: ${effective.cleanupPeriodDays} days`);
console.log(`Set by: ${provenance.cleanupPeriodDays?.source}`);
```

### `matchDeniedModels()`

Reports which of `models` a [`deniedModels`](/docs/en/settings-reference#deniedmodels) list blocks. `denied` holds one Boolean per model, `true` when an entry blocks it. `warnings` flags ignored input and entries that block more or less than they appear to. A `false` doesn't mean the model is allowed, because Claude Code also checks aliases and model overrides. This function is alpha and requires Agent SDK v0.3.323 or later.

```typescript theme={null}
function matchDeniedModels(
  models: readonly string[],
  deniedModels: readonly string[] | undefined
): Promise<{ denied: boolean[]; warnings: string[] }>;
```

### Alpha functions for session forks, Remote Control, and usage stats

The following alpha functions require Agent SDK v0.3.354 or later:

| Function | Description |
| :- | :- |
| `copyTranscriptForFork()` | Copies a session's transcript for a [fork](/docs/en/agent-sdk/sessions#fork-to-explore-alternatives) into a writable stream that your application passes in. Use it in place of [`forkSession()`](#forksession) to keep each message's UUID |
| `copySubagentsForFork()` | Copies subagent transcripts from a session to its fork |
| `loadRemoteControlHost()` | Returns functions for serving local folders over [Remote Control](/docs/en/remote-control) from your application |
| `readUsageStats()` | Counts sessions, messages, and tokens from local transcripts the way the [`/stats`](/docs/en/commands#all-commands) command does |

## Types

### `Options`

Configuration object for the `query()` function.

| Property | Type | Default | Description |
| :- | :- | :- | :- |
| `abortController` | `AbortController` | `new AbortController()` | Controller for cancelling operations |
| `additionalDirectories` | `string[]` | `[]` | Additional directories Claude can access. The SDK passes each entry to Claude Code as `--add-dir`, so with the `project` setting source Claude Code also [loads the directory's skills, commands, and subagents](/docs/en/permissions#additional-directories-grant-file-access-not-configuration) |
| `agent` | `string` | `undefined` | Agent name for the main thread. The agent must be defined in the `agents` option or in settings |
| `agents` | `Record<string, [`AgentDefinition`](#agentdefinition)>` | `undefined` | Programmatically define subagents |
| `agentProgressSummaries` | `boolean` | `false` | When `true`, generate one-line progress summaries for subagents and forward them on [`task_progress`](#sdktaskprogressmessage) events via the `summary` field. Applies to foreground and background subagents |
| `allowDangerouslySkipPermissions` | `boolean` | `false` | Required to switch a session that started in another permission mode to `bypassPermissions` mode through `setPermissionMode()`. See [plan mode](/docs/en/agent-sdk/permissions#plan-mode-plan) for how it interacts with `permissionMode: 'plan'` |
| `allowedTools` | `string[]` | `[]` | Tools to auto-approve, apart from the [calls that still need approval](/docs/en/agent-sdk/permissions#calls-an-allow-rule-never-approves). Claude can still call the session's other tools, so use the `disallowedTools` option to block one. If you name one of the [task-tracking tools](/docs/en/agent-sdk/todo-tracking#model-availability) here, Claude Code also opts the session in |
| `askWhenAutoModeCannotCheck` | `boolean` | `false` | Set to `true` to get tool calls in your `canUseTool` callback instead of denials when [auto mode](/docs/en/permission-modes#eliminate-prompts-with-auto-mode)'s safety check isn't available. Claude Code denies some itself, such as when the check times out, and denies all if the session loads any custom [auto mode block rule](/docs/en/auto-mode-config#override-the-block-and-allow-rules). Set this option only when a person answers the callback, because an allowed call runs unchecked. Requires Agent SDK v0.3.339 or later |
| `betas` | [`SdkBeta`](#sdkbeta)`[]` | `[]` | Enable beta features |
| `canUseTool` | [`CanUseTool`](#canusetool) | `undefined` | Custom permission function, invoked only when the [permission flow](/docs/en/agent-sdk/permissions#how-permissions-are-evaluated) falls through to a prompt. Not invoked for calls auto-approved by `allowedTools`, allow rules, or `permissionMode`. An allow rule doesn't pre-approve the [actions no mode auto-approves](/docs/en/permission-modes#actions-no-mode-auto-approves). See [`CanUseTool`](#canusetool) for details |
| `continue` | `boolean` | `false` | Continue the most recent conversation |
| `cwd` | `string` | `process.cwd()` | Current working directory |
| `debug` | `boolean` | `false` | Enable debug mode for the Claude Code process |
| `debugFile` | `string` | `undefined` | Write debug logs to a specific file path. Implicitly enables debug mode |
| `disallowedTools` | `string[]` | `[]` | Tools to deny. A bare name such as `"Bash"` removes the tool from Claude's context. A scoped rule such as `"Bash(rm *)"` leaves the tool available and denies matching calls in every permission mode, including `bypassPermissions`, for the command [as written](/docs/en/permissions#bash-rule-limits). See [Permissions](/docs/en/agent-sdk/permissions#allow-and-deny-rules) |
| `effort` | `'low' \| 'medium' \| 'high' \| 'xhigh' \| 'max'` | `undefined` | Controls how much effort Claude puts into its response. Works with adaptive thinking to guide thinking depth. See [adjust the effort level](/docs/en/model-config#adjust-effort-level) |
| `enableFileCheckpointing` | `boolean` | `false` | Enable file change tracking for rewinding. See [File checkpointing](/docs/en/agent-sdk/file-checkpointing) |
| `env` | `Record<string, string \| undefined>` | `process.env` | Environment variables. When set, this replaces the subprocess environment instead of merging with `process.env`, so pass `{ ...process.env, YOUR_VAR: 'value' }` to keep inherited variables like `PATH`. See [Handle slow or stalled API responses](#handle-slow-or-stalled-api-responses) for an example of this pattern, and [Environment variables](/docs/en/env-vars) for variables the underlying CLI reads. A settings file's [`env` block](/docs/en/settings-reference#env) can override your values; see [`settingSources`](#settingsource). Set `CLAUDE_AGENT_SDK_CLIENT_APP` to identify your app in the User-Agent header |
| `executable` | `'bun' \| 'deno' \| 'node'` | Auto-detected | JavaScript runtime to use |
| `executableArgs` | `string[]` | `[]` | Arguments to pass to the executable |
| `extraArgs` | `Record<string, string \| null>` | `{}` | Additional arguments |
| `fallbackModel` | `string` | `undefined` | Model to use if the primary model fails. Accepts a comma-separated list. For the order and the cap, see [Fallback model chains](/docs/en/model-config#fallback-model-chains). For guidance, see [Choose a model](/docs/en/agent-sdk/configuration#choose-a-model) |
| `forkSession` | `boolean` | `false` | When resuming with `resume`, fork to a new session ID instead of continuing the original session |
| `forwardSubagentText` | `boolean` | `false` | Forward subagent text and thinking blocks as assistant and user messages with `parent_tool_use_id` set, so consumers can render a nested transcript. Without this option, Claude Code omits the text and thinking blocks of a subagent that runs in the [foreground](/docs/en/sub-agents#run-subagents-in-foreground-or-background). For nested subagents, skills with `context: fork`, and the Claude Code version each needs, see [Follow subagent messages](/docs/en/headless#follow-subagent-messages) |
| `hooks` | `Partial<Record<`[`HookEvent`](#hookevent)`, `[`HookCallbackMatcher`](#hookcallbackmatcher)`[]>>` | `{}` | Hook callbacks for events |
| `includeHookEvents` | `boolean` | `false` | Include hook lifecycle events in the message stream as [`SDKHookStartedMessage`](#sdkhookstartedmessage), [`SDKHookProgressMessage`](#sdkhookprogressmessage), and [`SDKHookResponseMessage`](#sdkhookresponsemessage). Lifecycle events for `SessionStart` and `Setup` hooks are always included and don't need this option. Some hook events, such as `Notification`, `SessionEnd`, `PreCompact`, and `PostCompact`, never produce an `SDKHookStartedMessage`, even with this option. For those events, Claude Code still emits an `SDKHookProgressMessage` while a command hook that runs for more than a second produces output, and emits an `SDKHookResponseMessage` only when a hook [that runs in the background](/docs/en/hooks#run-hooks-in-the-background) finishes |
| `includePartialMessages` | `boolean` | `false` | Include partial message events |
| `loadTimeoutMs` | `number` | `60000` | *Alpha.* Timeout in milliseconds for each `sessionStore.load()` and `sessionStore.listSubkeys()` call during resume materialization. If the adapter doesn't settle within this window, the query fails instead of hanging. Ignored when `sessionStore` is not set |
| `managedSettings` | `Settings` | `undefined` | Policy-tier settings your host process supplies to the spawned session. On machines with admin-deployed managed settings, Claude Code ignores these unless the admin's highest-priority managed source sets `parentSettingsBehavior: 'merge'`, and never merges them while a [`policyHelper`](/docs/en/settings-reference#policyhelper) supplies managed settings. Merged values pass through a restrictive-only filter; [Restrict parent settings](/docs/en/claude-apps-gateway#restrict-parent-settings) covers what the filter admits and the `allowManaged*Only` locks. A host that sets [`CLAUDE_CODE_PROVIDER_MANAGED_BY_HOST`](/docs/en/env-vars) has three keys read straight from this payload instead: its [model configuration](/docs/en/model-config#restrict-model-selection) on Claude Code v2.1.222 or later, [`modelPricing`](/docs/en/settings-reference#modelpricing) when no managed source sets it on v2.1.246 or later, and its `ENABLE_TOOL_SEARCH` env entry on v2.1.247 or later |
| `maxBudgetUsd` | `number` | `undefined` | Stop the query when the client-side cost estimate reaches this USD value. The estimate can pass this value, so [leave headroom](/docs/en/agent-sdk/agent-loop#budget-headroom). Counts only the call's own spend; totals restored from a resumed session don't count. For accuracy caveats and reset behavior, see [Track cost and usage](/docs/en/agent-sdk/cost-tracking) |
| `maxThinkingTokens` | `number` | `undefined` | *Deprecated:* Use `thinking` instead. Maximum tokens for thinking process |
| `maxTurns` | `number` | `undefined` | Maximum agentic [turns](/docs/en/agent-sdk/agent-loop#turns-and-messages) |
| `mcpServers` | `Record<string, [`McpServerConfig`](#mcpserverconfig)>` | `{}` | MCP server configurations |
| `model` | `string` | Default from CLI | Claude model alias or full model name. See [accepted values and provider-specific IDs](/docs/en/model-config#available-models) |
| `onElicitation` | `(request: ElicitationRequest, options: { signal: AbortSignal }) => Promise<ElicitationResult>` | `undefined` | Callback for handling MCP elicitation requests. Called when an MCP server requests user input and no hook handles it first. When not provided, unhandled elicitation requests are declined automatically |
| `outputFormat` | `{ type: 'json_schema', schema: JSONSchema }` | `undefined` | Define output format for agent results. See [Structured outputs](/docs/en/agent-sdk/structured-outputs) for details |
| `outputStyle` | `string` | `undefined` | Not an `Options` field. Set `outputStyle` in the inline [`settings`](/docs/en/settings) object or a settings file instead. See [Activate an output style](/docs/en/agent-sdk/modifying-system-prompts#activate-an-output-style) |
| `pathToClaudeCodeExecutable` | `string` | Auto-resolved from bundled native binary | Path to Claude Code executable. Only needed if optional dependencies were skipped during install or your platform isn't in the supported set |
| `permissionMode` | [`PermissionMode`](#permissionmode) | `undefined` | Permission mode for the session. If you omit it and nothing else sets a permission mode, such as a [`permissions.defaultMode`](/docs/en/settings-reference#permissions-defaultmode) setting, the session starts in `default`. See [Permission modes](/docs/en/agent-sdk/permissions#permission-modes) |
| `permissionPromptToolName` | `string` | `undefined` | MCP tool name for permission prompts |
| `permissionPrompts` | `'host' \| 'none'` | `'host'` | Who answers permission prompts: `'host'` routes them to your [`canUseTool`](#canusetool) callback or the `permissionPromptToolName` tool, and `'none'` [denies the calls that would have prompted](/docs/en/agent-sdk/permissions#how-permissions-are-evaluated). Requires Claude Code v2.1.259 or later |
| `persistSession` | `boolean` | `true` | When `false`, Claude Code skips writing a transcript to disk, so you can't resume the session later. Some session files are [still saved to disk](/docs/en/claude-directory#plaintext-storage) |
| `planModeInstructions` | `string` | `undefined` | Custom workflow instructions for plan mode. When `permissionMode` is `'plan'`, this string replaces the default plan-mode workflow body. The CLI adds its plan-mode preamble and a footer that tells Claude how to hand over the plan |
| `plugins` | [`SdkPluginConfig`](#sdkpluginconfig)`[]` | `[]` | Load custom plugins from local paths. See [Plugins](/docs/en/agent-sdk/plugins) for details |
| `projectConfigRoot` | `string` | `undefined` | Absolute path of the trusted checkout that `cwd` is a worktree of. Claude Code reads project settings, `.mcp.json`, and the project's `.claude/` commands, agents, skills, workflows, routines, and output styles from this directory instead of `cwd`, and sets `CLAUDE_PROJECT_DIR` to it. Hooks, helper scripts such as `apiKeyHelper`, and stdio MCP servers start with this directory as their working directory. `CLAUDE.md` files and `.claude/rules/` still load from `cwd`. Requires Claude Code v2.1.275 or later |
| `promptSuggestions` | `boolean` | `false` | Enable prompt suggestions. After a turn, Claude Code emits a `prompt_suggestion` message carrying a predicted next user prompt. Claude Code generates no suggestion for some turns, such as while your account is close to or at its usage limit. See [When Claude Code skips suggestions](/docs/en/interactive-mode#when-claude-code-skips-suggestions) |
| `resume` | `string` | `undefined` | Session ID to resume |
| `resumeDropsTurn` | `string` | `undefined` | With `resumeSessionAt`: the prompt UUID of the turn the truncating resume intends to discard. Claude Code refuses the resume when the discarded range contains anything not attributable to that turn, such as absorbed queued messages or task notifications, and names the `--resume-drops-turn` flag in the rejection message. Only the Agent SDK and print-mode resumes read the pair. Requires Claude Code v2.1.223 or later |
| `resumeSessionAt` | `string` | `undefined` | Resume session at a specific message UUID |
| `sandbox` | [`SandboxSettings`](#sandboxsettings) | `undefined` | Configure sandbox behavior programmatically. See [Sandbox settings](#sandboxsettings) for details |
| `sessionId` | `string` | Auto-generated | Use a specific UUID for the session instead of auto-generating one |
| `sessionStore` | [`SessionStore`](/docs/en/agent-sdk/session-storage#the-sessionstore-interface) | `undefined` | Mirror session transcripts to an external backend so another host can resume them. See [Persist sessions to external storage](/docs/en/agent-sdk/session-storage) |
| `sessionStoreFlush` | `'batched' \| 'eager'` | `'batched'` | *Alpha.* Flush mode for `sessionStore`. Ignored when `sessionStore` is not set |
| `settings` | `string \| Settings` | `undefined` | Inline [settings](/docs/en/settings) object, a settings file path, or an inline JSON string. Populates the flag-settings layer in the [precedence order](/docs/en/settings#settings-precedence). Change at runtime with [`applyFlagSettings()`](#applyflagsettings) |
| `settingsDelivery` | `'argv' \| 'initialize'` | `'argv'` | How the inline `settings` and `sandbox` options reach Claude Code. The `'argv'` value passes them as a command-line argument, and `'initialize'` sends them over stdin. Requires Agent SDK v0.3.345 or later. The `'initialize'` value also requires Claude Code v2.1.327 or later |
| `settingSources` | [`SettingSource`](#settingsource)`[]` | CLI defaults (all sources) | Control which filesystem settings to load. Pass `[]` to disable user, project, and local settings. [Endpoint-managed policy](/docs/en/managed-settings#delivery-mechanisms) loads regardless; server-managed settings are fetched when the session authenticates with an organization credential on an [eligible configuration](/docs/en/server-managed-settings#platform-availability). See [Use Claude Code features](/docs/en/agent-sdk/claude-code-features#what-settingsources-does-not-control) |
| `skills` | `string[] \| 'all'` | `undefined` | Limits the main agent's skills. Pass `'all'` to enable every discovered skill, or a list of skill names. Pass exact names only. On Agent SDK v0.3.221 or later, the SDK rejects malformed and wildcard-form names with an error before starting the Claude Code process. If you also pass `tools`, include `'Skill'` in that list. See [Skills](/docs/en/agent-sdk/skills) |
| `spawnClaudeCodeProcess` | `(options: SpawnOptions) => SpawnedProcess` | `undefined` | Custom function to spawn the Claude Code process. Use to run Claude Code in VMs, containers, or remote environments |
| `stderr` | `(data: string) => void` | `undefined` | Callback for stderr output |
| `strictMcpConfig` | `boolean` | `false` | Use the servers passed in `mcpServers` and ignore project `.mcp.json`, user settings, plugin-provided MCP servers, and [claude.ai connectors](/docs/en/mcp#use-mcp-servers-from-claude-ai) |
| `systemPrompt` | `string \| string[] \| { type: 'custom'; prompt: string \| string[]; snapshot?: boolean } \| { type: 'preset'; preset: 'claude_code'; append?: string; excludeDynamicSections?: boolean; snapshot?: boolean }` | `undefined` (minimal prompt) | System prompt configuration. Pass a string for a custom prompt, or `{ type: 'preset', preset: 'claude_code' }` to use Claude Code's system prompt. Pass an array of strings with the exported `SYSTEM_PROMPT_DYNAMIC_BOUNDARY` constant between the static and per-request parts to [cache the static part of a custom prompt](/docs/en/agent-sdk/modifying-system-prompts#cache-the-static-part-of-a-custom-prompt). When using the preset object form, add `append` to extend it with additional instructions, and set `excludeDynamicSections: true` to move per-session context into the first user message for [better prompt-cache reuse across machines](/docs/en/agent-sdk/modifying-system-prompts#improve-prompt-caching-across-users-and-machines). Set `snapshot: false` to rebuild the prompt on every request instead of [reusing the prompt the session recorded on its first request](/docs/en/agent-sdk/modifying-system-prompts#change-the-prompt-of-an-existing-session). To set `snapshot` on a custom prompt, pass the `{ type: 'custom', prompt }` form. The `{ type: 'custom' }` form and the `snapshot` field require TypeScript Agent SDK v0.3.257 or later |
| `taskBudget` | `{ total: number }` | `undefined` | *Alpha.* API-side task budget in tokens. When set, the model is told its remaining token budget so it can pace tool use and wrap up before the limit |
| `thinking` | [`ThinkingConfig`](#thinkingconfig) | `{ type: 'adaptive' }` for supported models | Controls Claude's thinking/reasoning behavior. See [`ThinkingConfig`](#thinkingconfig) for options |
| `title` | `string` | `undefined` | Display title for the session. When resuming via `resume` or `continue`, the resumed session's persisted title takes precedence; use [`renameSession()`](#renamesession) to retitle an existing session |
| `toolAliases` | `Record<string, string>` | `undefined` | Map built-in tool names to MCP tool names so Claude calls your MCP implementation in place of the built-in. For example, `{ Bash: 'mcp__workspace__bash' }` |
| `toolConfig` | [`ToolConfig`](#toolconfig) | `undefined` | Configuration for built-in tool behavior. See [`ToolConfig`](#toolconfig) for details |
| `tools` | `string[] \| { type: 'preset'; preset: 'claude_code' }` | `undefined` | Tool configuration. Pass an array of tool names or use the preset to get Claude Code's default tools |
| `verbatimPrompts` | `boolean` | `false` | Deliver every prompt as written. The SDK sends each user message with `client_composed: true`. See [`client_composed`](#sdkusermessage) for what Claude Code skips on those messages. Use this option when your prompt text includes content the end user didn't type. For per-turn control, leave it off and set `client_composed` on individual streamed messages instead. Requires TypeScript Agent SDK v0.3.280 or later and Claude Code v2.1.248 or later; the Claude Code version bundled with those SDK versions satisfies the Claude Code requirement |

#### Handle slow or stalled API responses

The CLI subprocess reads several environment variables that control API timeouts and stall detection. Pass them through the `env` option:

```typescript theme={null}
import { query } from "@anthropic-ai/claude-agent-sdk";

const result = query({
  prompt: "Analyze this code",
  options: {
    env: {
      ...process.env,
      API_TIMEOUT_MS: "120000",
      CLAUDE_CODE_MAX_RETRIES: "2",
      CLAUDE_ASYNC_AGENT_STALL_TIMEOUT_MS: "120000",
    },
  },
});
```

* [`API_TIMEOUT_MS`](/docs/en/env-vars): how long each request attempt can wait for response headers, in milliseconds. It doesn't limit how long a streaming response runs after the headers arrive. Default `600000`. Applies to the main loop and all subagents.
* `CLAUDE_CODE_MAX_RETRIES`: maximum API retries. Default `10`, capped at `15`. Each retry gets its own `API_TIMEOUT_MS` window.

  For unattended runs that need to wait through longer outages, set [`CLAUDE_CODE_RETRY_WATCHDOG=1`](/docs/en/errors#tune-retry-behavior) to keep retrying transient capacity errors. With `CLAUDE_CODE_RETRY_WATCHDOG` set on v2.1.199 or later, the cap doesn't apply, and the default for other transient errors is `300`.
* `CLAUDE_ASYNC_AGENT_STALL_TIMEOUT_MS`: stall watchdog for subagents. While the stream watchdog is on, the default is `CLAUDE_STREAM_IDLE_TIMEOUT_MS` plus 5 minutes, which comes to `600000` unless you raise that variable. With the stream watchdog off, the default is `600000`. Before v2.1.257, the default was always `600000`.

  The timer resets on each stream event. On a stall, Claude Code aborts the subagent and reports the stall to the parent. For a background subagent, it also marks the task failed and attaches any partial result.
* `CLAUDE_ENABLE_STREAM_WATCHDOG` with `CLAUDE_STREAM_IDLE_TIMEOUT_MS`: stream watchdog that aborts the request when headers have arrived but the response body stops streaming. The watchdog is on by default for all providers; set `CLAUDE_ENABLE_STREAM_WATCHDOG=0` to disable it. `CLAUDE_STREAM_IDLE_TIMEOUT_MS` defaults to `300000` and is clamped to that minimum. After the abort, [Automatic retries](/docs/en/errors#automatic-retries) covers what Claude Code does, based on how far the response had progressed.

  While the watchdog waits out a response that a gateway behind `ANTHROPIC_BASE_URL` holds open with keep-alive pings, a host that sets `includePartialMessages` keeps receiving `ping` [stream events](#sdkpartialassistantmessage), so read those frames as liveness rather than timing the session out on silence. Before v2.1.257, the frames stopped 5 minutes after the last real stream event.

### `Query` object

Interface returned by the `query()` function.

```typescript theme={null}
interface Query extends AsyncGenerator<SDKMessage, void> {
  interrupt(): Promise<SDKControlInterruptResponse | undefined>;
  rewindFiles(
    userMessageId: string,
    options?: { dryRun?: boolean }
  ): Promise<RewindFilesResult>;
  setPermissionMode(mode: PermissionMode): Promise<void>;
  setModel(model?: string): Promise<void>;
  setMaxThinkingTokens(maxThinkingTokens: number | null): Promise<void>;
  applyFlagSettings(settings: {
    [K in keyof Settings]?: K extends 'effortLevel'
      ? 'low' | 'medium' | 'high' | 'xhigh' | 'max' | null
      : Settings[K] | null;
  }): Promise<void>;
  updateSettings(
    source: 'localSettings' | 'userSettings',
    settings: Record<string, unknown>,
  ): Promise<void>;
  initializationResult(): Promise<SDKControlInitializeResponse>;
  reinitialize(): Promise<SDKControlInitializeResponse>;
  supportedCommands(): Promise<SlashCommand[]>;
  supportedModels(): Promise<ModelInfo[]>;
  supportedAgents(): Promise<AgentInfo[]>;
  mcpServerStatus(): Promise<McpServerStatus[]>;
  getContextUsage(opts?: {
    detail?: 'summary' | 'full';
  }): Promise<SDKControlGetContextUsageResponse>;
  readFile(
    path: string,
    options?: { maxBytes?: number; encoding?: 'utf-8' | 'base64' }
  ): Promise<SDKControlReadFileResponse | null>;
  reloadPlugins(options?: {
    holdOnCacheImpact?: boolean;
    addPlugins?: SdkPluginConfig[];
  }): Promise<SDKControlReloadPluginsResponse>;
  reloadSkills(): Promise<SDKControlReloadSkillsResponse>;
  reloadOutputStyles(): Promise<SDKControlReloadOutputStylesResponse>;
  seedReadState(path: string, mtime: number): Promise<void>;
  accountInfo(): Promise<AccountInfo>;
  reconnectMcpServer(serverName: string): Promise<void>;
  toggleMcpServer(serverName: string, enabled: boolean): Promise<void>;
  setMcpServers(servers: Record<string, McpServerConfig>): Promise<McpSetServersResult>;
  setMcpPermissionModeOverride(
    serverName: string,
    mode: 'default' | 'auto' | null
  ): Promise<{ warning?: string }>;
  readMcpResource(serverName: string, uri: string): Promise<SDKControlMcpReadResourceResponse>;
  streamInput(stream: AsyncIterable<SDKUserMessage>): Promise<void>;
  stopTask(taskId: string): Promise<void>;
  backgroundTasks(toolUseId?: string): Promise<boolean>;
  close(): void;
}
```

#### Methods

| Method | Description |
| :- | :- |
| `interrupt()` | Interrupts the query. Only available in streaming input mode. When the CLI advertises the `interrupt_receipt_v1` capability in [`SDKSystemMessage.capabilities`](#sdksystemmessage), resolves with an [`SDKControlInterruptResponse`](#sdkcontrolinterruptresponse) listing the messages that were pending when the interrupt arrived. Resolves `undefined` on CLIs before v2.1.205 |
| `rewindFiles(userMessageId, options?)` | Restores files to their state at the specified user message. Pass `{ dryRun: true }` to preview changes. Requires `enableFileCheckpointing: true`. See [File checkpointing](/docs/en/agent-sdk/file-checkpointing) |
| `setPermissionMode()` | Changes the permission mode (only available in streaming input mode) |
| `setModel()` | Changes the model (only available in streaming input mode). Passing `undefined` or the string `"default"` resets to [Claude Code's default model](/docs/en/model-config). A session in `auto` mode [changes to `default` mode](/docs/en/agent-sdk/permissions#auto-mode-auto) if the new model doesn't support auto mode |
| `setMaxThinkingTokens()` | *Deprecated:* Use the `thinking` option instead. Changes the maximum thinking tokens. Pass `null` to undo earlier calls and restore the `thinking` or `maxThinkingTokens` option the session started with |
| `applyFlagSettings(settings)` | Merges settings into the session's flag settings layer at runtime (only available in streaming input mode). See [`applyFlagSettings()`](#applyflagsettings) |
| `updateSettings(source, settings)` | Writes one allowlisted key to the project's local settings file or your user settings file, so the value persists for later sessions. See [`updateSettings()`](#updatesettings). Requires TypeScript SDK v0.3.257 or later, which bundles Claude Code v2.1.257 |
| `initializationResult()` | Returns the full initialization result including supported commands, models, account info, and output style configuration |
| `reinitialize()` | Re-sends the `initialize` control request to the running CLI and returns a fresh result instead of the cached first-connect result. Use it after a transport gap, such as reattaching to a session after a disconnect, so pending permission requests reach your `canUseTool` callback again. Make the callback idempotent per request ID, because a request whose response was lost is dispatched again. Requires Claude Code v2.1.195 or later |
| `supportedCommands()` | Returns available commands. From Agent SDK v0.3.216 the list reflects mid-session command changes; see [`SDKCommandsChangedMessage`](#sdkcommandschangedmessage) |
| `supportedModels()` | Returns available models with display info |
| `supportedAgents()` | Returns available subagents as [`AgentInfo`](#agentinfo)`[]` |
| `mcpServerStatus()` | Returns the status of connected MCP servers as [`McpServerStatus`](#mcpserverstatus)`[]` |
| `getContextUsage(opts?)` | Returns an [`SDKControlGetContextUsageResponse`](#sdkcontrolgetcontextusageresponse) breaking down the session's context window usage by category, skill, and tool. With the default `detail`, it includes the data `/context` shows in an interactive session, computed with token-counting API requests that don't appear in the message stream; see [how these requests are handled](#sdkcontrolgetcontextusageresponse). The [`detail` option](#sdkcontrolgetcontextusageresponse) requires Agent SDK v0.3.257 or later |
| `readFile(path, options?)` | Reads a file from the session's filesystem. Claude Code resolves the path against `cwd`; [What `readFile()` can read](#what-readfile-can-read) lists the files it serves. Pass `{ maxBytes }` to change the read cap (default 1 MB, ceiling 10 MB) and `{ encoding: 'base64' }` for binary files such as images. Resolves with an [`SDKControlReadFileResponse`](#sdkcontrolreadfileresponse), or `null` on permission denial, a missing file, or a transport error. Requires TypeScript SDK v0.2.121 or later |
| `reloadPlugins(options?)` | Reloads plugins from disk, so plugins you install or edit mid-session reach the running session. Resolves with an [`SDKControlReloadPluginsResponse`](#sdkcontrolreloadpluginsresponse) listing the session's commands, subagents, plugins, and MCP server status. Requires Agent SDK v0.2.85 or later. The [`holdOnCacheImpact` option](#sdkcontrolreloadpluginsresponse) requires Agent SDK v0.3.268 or later. The [`addPlugins` option](#load-more-plugin-folders-with-addplugins) requires Agent SDK v0.3.301 or later |
| `reloadSkills()` | Reloads skills from disk, so skills you add or edit mid-session become available to the running session. Resolves with an [`SDKControlReloadSkillsResponse`](#sdkcontrolreloadskillsresponse) listing the skills available after the reload. Requires Agent SDK v0.3.163 or later |
| `reloadOutputStyles()` | Re-reads [output styles](/docs/en/output-styles) from disk, so a style file you add or edit mid-session becomes available to the running session. Resolves with an [`SDKControlReloadOutputStylesResponse`](#sdkcontrolreloadoutputstylesresponse) listing the style names available after the reload. Requires Agent SDK v0.3.261 or later |
| `seedReadState(path, mtime)` | Marks a file as already read so a later Edit doesn't fail with `File has not been read yet`. See [`seedReadState()`](#seedreadstate). Requires TypeScript SDK v0.2.83 or later |
| `accountInfo()` | Returns account information |
| `reconnectMcpServer(serverName)` | Reconnect an MCP server by name. If the name also matches an entry in a settings file such as `.mcp.json` or `~/.claude.json`, Claude Code reconnects the server you configured through [`mcpServers`](#options) or `setMcpServers()`, not the settings-file entry. That resolution order requires Claude Code v2.1.257 or later |
| `toggleMcpServer(serverName, enabled)` | Enable or disable an MCP server by name, with the same name resolution as `reconnectMcpServer()`. Disabling a server disconnects it and removes its tools. See [`toggleMcpServer()`](#togglemcpserver) for the Claude Code version this needs for each kind of server |
| `setMcpServers(servers)` | Replace the MCP servers this method manages: servers added through it and [in-process SDK servers](#createsdkmcpserver). Resolves with an [`McpSetServersResult`](#mcpsetserversresult) naming which servers were added and removed, and any errors; that section says which other servers stay connected |
| `setMcpPermissionModeOverride(serverName, mode)` | Overrides the permission mode for one MCP server's tools with a stricter mode than the session's, or clears the override with `null`. Only available in streaming input mode. See [`setMcpPermissionModeOverride()`](#setmcppermissionmodeoverride). Requires TypeScript SDK v0.3.187 or later |
| `readMcpResource(serverName, uri)` | *Alpha.* Reads one MCP Apps `ui://` resource from a connected MCP server so your application can render a tool's widget. Resolves with an [`SDKControlMcpReadResourceResponse`](#sdkcontrolmcpreadresourceresponse). Requires TypeScript Agent SDK v0.3.280 or later |
| `streamInput(stream)` | Stream user messages to the session. The SDK closes the session's input when the stream ends |
| `stopTask(taskId)` | Stop a running background task by ID |
| `backgroundTasks(toolUseId?)` | Moves the running Bash commands and subagents that the turn is waiting on to the background, the same as pressing Ctrl+B in the interactive terminal. See [`backgroundTasks()`](#backgroundtasks). Requires TypeScript SDK v0.2.139 or later |
| `close()` | Close the query and terminate the underlying process. Forcefully ends the query and cleans up all resources |

#### `setMcpPermissionModeOverride()`

Overrides the permission mode for one MCP server's tools with a stricter mode than the session's, or clears the override with `null`. Use it when a session runs in a mode that skips per-action prompts but one server's tools should still be reviewed. Requires TypeScript SDK v0.3.187 or later.

Pass one of three values as `mode`:

* `'default'`: Claude Code evaluates that server's tool calls as [Manual mode](/docs/en/permission-modes#available-modes) does.
* `'auto'`: Claude Code routes that server's tool calls through the [auto mode](/docs/en/permission-modes#eliminate-prompts-with-auto-mode) classifier. Claude Code rejects this value when the classifier isn't available to the session.
* `null`: clears the override.

The override only takes effect while the session is in a mode that skips per-action prompts: `bypassPermissions` or `auto`. In any other session mode Claude Code ignores the override, so it can never widen what the session allows.

The promise resolves with `{ warning }` when no server by that name is known yet. Claude Code stores the override anyway and applies it once a server with that exact name connects, so the warning is a typo check, not a failure.

Only available in streaming input mode, the same constraint as `setModel()` and `setPermissionMode()`.

#### `seedReadState()`

Marks a file as already read so a later Edit doesn't fail with `File has not been read yet`. Use it when your application has dropped an earlier `Read` result from the conversation context and Claude will edit that file next. Requires TypeScript SDK v0.2.83 or later.

Pass `mtime` as the file's modification time at the moment of that earlier read, in whole milliseconds since the epoch, for example `Math.floor(stat.mtimeMs)`. If the file on disk changed after that time, Claude Code skips the mark.

The promise resolves whether or not the file was marked, so a resolved promise doesn't tell you which happened.

#### `backgroundTasks()`

Moves the running Bash commands and subagents that the turn is waiting on to the background, the same as pressing Ctrl+B in the interactive terminal. Pass the `toolUseId` of a tool call to background only the Bash command or subagent that call started, or omit it to background every foreground task. Requires TypeScript SDK v0.2.139 or later.

Each backgrounded tool call returns to Claude immediately with a running-in-the-background result, the turn continues, and Claude Code emits an [`SDKTaskNotificationMessage`](#sdktasknotificationmessage) when the task finishes.

In a session where background tasks are enabled, the promise resolves to a boolean:

* **`true`**: a task was backgrounded, or you omitted `toolUseId`.
* **`false`**: the `toolUseId` you passed matched no foreground task.

If background tasks are disabled for the session, such as with [`CLAUDE_CODE_DISABLE_BACKGROUND_TASKS`](/docs/en/env-vars), the promise rejects instead and nothing is backgrounded.

#### `applyFlagSettings()`

Changes [settings](/docs/en/settings) on a running session without restarting the query. Use it when a setting that has no dedicated setter needs to change mid-session, such as tightening `permissions` after the agent reads untrusted input. `setModel()` and `setPermissionMode()` are dedicated setters for those two keys; `applyFlagSettings()` is the general form that accepts any subset of the settings keys.

To change the permission mode mid-session, call the `setPermissionMode()` method. If you pass the `permissions.defaultMode` key to `applyFlagSettings()`, the running session keeps its permission mode.

Only some keys take effect mid-session:

* **Applied on the next turn**: `ultracode`, `permissions` rules, `permissions.additionalDirectories`, `hooks`, `skillOverrides`, `agent`. Switching `agent` also applies that agent's model override and hooks on the next turn. Its system prompt applies on the next turn. In a session that [reuses a recorded system prompt](/docs/en/agent-sdk/modifying-system-prompts#change-the-prompt-of-an-existing-session), it applies once the session is compacted.
* **Applied by the next turn, and can apply sooner when you turn it off**: `fastMode`
* **Applied during the current turn**: `model`. If you switch `model` while Claude is working on a turn, the response Claude is already generating finishes on the old model, and the rest of the turn, starting with the next call Claude Code makes to the model, uses the new one. Subagents keep their own model. Before v2.1.212, a mid-turn switch waited for the next turn.
* **Applied by the next turn**: `effortLevel`. The level applies from Claude Code's next call to the model. If [changing effort keeps the prompt cache](/docs/en/prompt-caching#changing-effort-level), as on Claude Opus 5.5 with an API key or a Claude subscription, expect it on the next turn instead.
* **No effect mid-session**: the system prompt options. These are resolved once at startup, so the running session keeps the original value even though the call succeeds. To change them, start a new session.

`effortLevel` accepts an [effort level](/docs/en/model-config#adjust-effort-level) name. It also accepts `"ultracode"`, which requests `xhigh` effort with [ultracode](/docs/en/workflows#let-claude-decide-with-ultracode) on. `applyFlagSettings()` declares `effortLevel` without that value, so in TypeScript pass `{ ultracode: true, effortLevel: "xhigh" }` for the same result, or the [`ultracode`](/docs/en/settings-reference#ultracode) key alone to turn ultracode on at the session's current effort level. The `ultracode` value requires Claude Code v2.1.203 or later and is accepted only by `applyFlagSettings()`, not by the `effortLevel` key in a settings file. Before v2.1.284, the `ultracode` key alone also set the level to `xhigh`.

The values are written to the flag-settings layer, merged over what the inline `settings` option of `query()` set at startup. This is the same tier the [on-page precedence section](#settings-precedence) calls programmatic options. `effortLevel` is an exception: the level you pass replaces one from `--effort` or settings, managed settings included, as the [effort resolution order](/docs/en/model-config#adjust-effort-level) shows.

Successive calls shallow-merge top-level keys. A second call with `{ permissions: {...} }` replaces the entire `permissions` object from the prior call rather than deep-merging into it.

To clear a key you set with `applyFlagSettings()`, pass `null` for that key. Most keys then fall back first to a value that the `settings` option of `query()` set at startup, then to lower-precedence sources. A cleared `model` resets to [Claude Code's default model](/docs/en/model-config), even when a settings file sets `model`. Passing `undefined` has no effect because JSON serialization drops it.

Three keys besides `model` reset session state instead of falling back:

* `effortLevel: null` returns the session to the model's default effort level, not to the `effort` option of `query()` or an `effortLevel` from a settings file.
* `agent: null` runs the main thread with no agent, starting with the next turn, rather than restoring the `agent` option of `query()` or an `agent` from a settings file. If the cleared agent had applied its own model, the session returns to the model it resolved at startup.
* `ultracode: null` turns ultracode off, as `false` does, rather than restoring an `ultracode` value from a settings file. The session keeps its current effort level, so pass `effortLevel` in the same call to change it.

Only available in streaming input mode, the same constraint as `setModel()` and `setPermissionMode()`.

The example below switches the active model mid-session, then clears the override so the model resets to [Claude Code's default model](/docs/en/model-config).

```typescript theme={null}
import { query } from "@anthropic-ai/claude-agent-sdk";

const q = query({ prompt: messageStream });

// Override the model for the rest of the session
await q.applyFlagSettings({ model: "claude-opus-4-6" });

// Later: clear the override; the model resets to Claude Code's default
await q.applyFlagSettings({ model: null });
```

> [!NOTE]
>
> `applyFlagSettings()` is TypeScript-only. The Python SDK does not expose an equivalent method.

#### `updateSettings()`

Writes one allowlisted key to a settings file on disk, so the value persists for later sessions that load that source. Each source accepts one key, with a string value:

* **`"localSettings"`**: accepts `outputStyle` and merges it into the project's local settings file, `.claude/settings.local.json`. The new style takes effect on the session's next request.
* **`"userSettings"`**: accepts `effortLevel` and saves it as the default [effort level](/docs/en/model-config#adjust-effort-level) for the session's current model, under [`modelSettings`](/docs/en/settings-reference#modelsettings) in your user settings file. Passing `max` writes nothing, because `max` is session-only. The running session keeps its current effort level either way, so call [`applyFlagSettings()`](#applyflagsettings) when you also want to change that. This source requires TypeScript SDK v0.3.277 or later, which bundles Claude Code v2.1.277.

The call rejects when the request carries any other key, when the session runs over a remote transport, and when the session's [`settingSources`](#options) exclude the source you name. Deleting a key isn't supported.

#### `toggleMcpServer()`

Disabling a server disconnects it and removes its tools from the session. For servers you added mid-session and for in-process servers, this depends on your Claude Code version:

* A stdio, SSE, or HTTP server you added mid-session with `setMcpServers()`: removing its tools requires Claude Code v2.1.285 or later.
* An in-process server you created with [`createSdkMcpServer()`](#createsdkmcpserver), whether you passed it in `mcpServers` or with `setMcpServers()`: disconnecting it and removing its tools requires Claude Code v2.1.286 or later. Disabling one also fails its tool calls that are still running, so Claude receives an error result for each of them immediately, without waiting for your handler to return.

For a stdio, SSE, or HTTP server, Claude Code also [saves your choice for the project](/docs/en/mcp#disable-a-server-without-removing-it).

### `WarmQuery`

Handle returned by [`startup()`](#startup). The subprocess is already spawned and initialized, so calling `query()` on this handle writes the prompt directly to a ready process with no startup latency.

```typescript theme={null}
interface WarmQuery extends AsyncDisposable {
  query(prompt: string | AsyncIterable<SDKUserMessage>): Query;
  close(): void;
}
```

#### Methods

| Method | Description |
| :- | :- |
| `query(prompt)` | Send a prompt to the pre-warmed subprocess and return a [`Query`](#query-object). Can only be called once per `WarmQuery` |
| `close()` | Close the subprocess without sending a prompt. Use this to discard a warm query that is no longer needed |

`WarmQuery` implements `AsyncDisposable`, so it can be used with `await using` for automatic cleanup.

### `SpareProcess`

*Alpha.* Handle returned by [`prewarm()`](#prewarm): a started Claude Code process that isn't bound to a session yet and can be claimed once. Requires TypeScript Agent SDK v0.3.282 or later.

```typescript theme={null}
interface SpareProcess extends AsyncDisposable {
  claim(params: {
    prompt: string | AsyncIterable<SDKUserMessage>;
    options: ClaimOptions;
  }): Query;
  readonly claimed: Promise<{ cwd: string; sessionId: string; parkedMs?: number; sdkMcpSettled: boolean }>;
  readonly exited: Promise<void>;
  close(): void;
}
```

#### Members

| Member | Description |
| :- | :- |
| `claim({ prompt, options })` | Bind the spare to a session in `options.cwd` and send its first message. Returns a [`Query`](#query-object) synchronously, as `query()` does. Can only be called once |
| `claimed` | Resolves with the session's working directory and ID once Claude Code accepts the claim. Rejects when Claude Code refuses the claim, when the process exited or was closed first, and, with a message that starts with `option_not_applied`, when the session is running without the `model` or `maxThinkingTokens` you asked for |
| `exited` | Settles when the process exits, claimed or not. Replace a spare that exits before you claim it |
| `close()` | Terminate the process. Before a claim this discards the spare and rejects `claimed` |

`options.cwd` is required. A claim can also set `additionalDirectories`, `model`, `permissionMode`, `maxThinkingTokens`, a flag-settings overlay in `settings`, `appendSystemPrompt`, `title`, `agents`, and per-session tokens in `env`.

Claude Code can refuse a claim, for example for a folder that doesn't exist or one whose project settings set `env`, `agent`, or `model`. After a refusal, a prompt that `claim()` already sent gets an error result whose text starts with `not_claimed`, and the returned query then throws. Wrap the query's loop in a try block to continue past the throw. When `claimed` rejects with a message that starts with `option_not_applied`, the session is running without the `model` or `maxThinkingTokens` you asked for. After any other rejection your prompt hasn't run, so start the session with `query()` instead.

### `SDKControlInitializeResponse`

Return type of `initializationResult()`. Contains session initialization data.

```typescript theme={null}
type SDKControlInitializeResponse = {
  commands: SlashCommand[];
  agents: AgentInfo[];
  output_style: string;
  available_output_styles: string[];
  models: ModelInfo[];
  account: AccountInfo;
  fast_mode_state?: "off" | "cooldown" | "on";
  fast_mode_disabled_reason?: FastModeDisabledReason;
  hooks_applied?: boolean;
  sdk_mcp_manifests_parked?: Record<
    string,
    | "parked"
    | "already_connected"
    | "protocol_version_mismatch"
    | "malformed"
    | "not_honoured"
  >;
  claude_code_version?: string;
};
```

`hooks_applied` reports whether Claude Code registered the `hooks` that the `initialize` request carried. The SDK sends that request once when the session starts and again on each [`reinitialize()`](#query-object) call. The field requires Agent SDK v0.3.238 or later.

Claude Code omits the field when the request carried no hooks. When the request carried hooks, the value depends on whether the request is the session's first initialize and, for a repeated one, on how it reached the session:

* `true`: Claude Code registered the hooks. A session's first initialize returns this value. A repeated initialize sent over the CLI's stdin also returns `true`. In that case the hooks in the new request replace the hooks registered earlier.
* `false`: Claude Code ignored the hooks. A repeated initialize sent to a remote session returns this value, so a second client that joins a session can't replace the hooks the first client registered.

Before Agent SDK v0.3.238, the response never carried the field, and Claude Code ignored `hooks` on every repeated initialize.

The request's `sdkMcpServerManifests` field and the response's `sdk_mcp_manifests_parked` field are for the in-process [SDK MCP servers](/docs/en/agent-sdk/custom-tools) you created with [`createSdkMcpServer()`](#createsdkmcpserver). Your application doesn't set or read either field.

`claude_code_version` is the Claude Code version of the process that runs the session's turns. It is the same value the [`SDKSystemMessage`](#sdksystemmessage) init message carries, so you can read the CLI version before the first turn.

* The field requires Agent SDK v0.3.296 or later, which bundles Claude Code v2.1.296.
* If the field is `undefined` and you set `pathToClaudeCodeExecutable`, point it at Claude Code v2.1.296 or later.

The response always reports `fast_mode_state`, and when something blocks [fast mode](/docs/en/fast-mode), `fast_mode_disabled_reason` carries the reason code alongside it, so you can explain the blocked state instead of re-deriving availability. Both behaviors require Claude Code v2.1.219 or later. Before v2.1.219, the response omitted `fast_mode_state` when fast mode wasn't available and never carried a reason. For the reason codes and their meanings, see [`fast_mode_disabled_reason`](#sdkresultmessage) on the result message.

The control-response wrapper for a successful `initialize` also carries a `pending_permission_requests` array. The field is on the response wrapper itself, not in the `SDKControlInitializeResponse` payload above. Each entry is a complete `control_request` message with the same `{ type: "control_request", request_id, request }` shape the session streams for permission requests while running.

The array lists the permission requests that this Claude Code process has issued and not yet resolved. The SDK reads the array for you and dispatches each entry to your [`canUseTool`](#canusetool) callback, the same redelivery that [`reinitialize()`](#query-object) triggers after a transport gap. Handle repeated request IDs idempotently, because an entry can repeat a request the callback already received before the connection dropped.

The array is always present on a successful `initialize` response and is empty when this process has no unresolved permission request. Requires Claude Code v2.1.268 or later. Earlier versions could omit the field, so if you parse the wire protocol yourself, treat a missing field as an older CLI rather than as proof that nothing is pending.

### `SDKControlInterruptResponse`

The interrupt receipt: the value [`interrupt()`](#query-object) resolves with on a CLI that advertises the `interrupt_receipt_v1` capability in [`SDKSystemMessage.capabilities`](#sdksystemmessage). Requires Claude Code v2.1.205 or later. Earlier CLIs answer the interrupt with an empty success payload, so `interrupt()` resolves to `undefined`.

```typescript theme={null}
type SDKControlInterruptResponse = {
  still_queued: string[];
  cancelled?: string[];
};
```

`still_queued` lists the UUIDs of the user messages that were pending when the interrupt arrived: messages still in the queue, plus any messages Claude Code had already taken off the queue for the next turn. Once the session's first turn has started, Claude Code processes the listed messages after the interrupt unless you cancel them first, and can merge several into one turn. If you interrupt before the first turn starts, Claude Code aborts that turn as soon as it starts, and the listed messages in that turn get no response.

Use the receipt to decide whether to resend anything. A listed message that you don't cancel enters the conversation whether or not it gets a response, so resending it delivers it to Claude twice.

Interpret the list with these caveats:

* Only messages that were enqueued with a UUID appear. An empty array doesn't mean nothing else will run.
* Only main-thread messages are listed. Messages addressed to a subagent are out of scope.
* The list can include UUIDs your client never sent, such as [session-scoped scheduled task](/docs/en/scheduled-tasks) triggers. Ignore UUIDs you don't recognize instead of treating them as an error.

A client that drives the CLI's control protocol directly, rather than through `interrupt()`, can set `cancel_queued: true` on the `interrupt` control request. Claude Code v2.1.219 and later advertises support with the `interrupt_cancel_queued_v1` capability in [`SDKSystemMessage.capabilities`](#sdksystemmessage); older CLIs ignore the field and leave queued messages to run as usual. Such an interrupt also cancels every message that would otherwise be listed under `still_queued`: the receipt lists them under `cancelled` instead, `still_queued` is empty, and none of them run.

The `cancelled` list carries the same caveats as `still_queued`. The `interrupt()` method never sends `cancel_queued`, so receipts it resolves with don't carry `cancelled`.

The receipt is a snapshot taken at the moment the interrupt is processed, and on a clean interrupt it arrives before the interrupted turn's [`SDKResultMessage`](#sdkresultmessage). Read the receipt rather than inspecting the queue after that result: the loop starts the next queued turn immediately, so the queue you inspect after the result has already changed.

### `SDKControlGetContextUsageResponse`

Return type of [`getContextUsage()`](#query-object). With the default `detail`, the response includes the payload Claude Code renders for the `/context` command in an interactive session. Alongside the token counts, that payload carries display fields such as `color` and `gridRows` that Claude Code uses to draw the `/context` usage grid.

The method's optional `detail` argument chooses how Claude Code counts each category. The `detail` argument requires Agent SDK v0.3.257 or later.

* **`'full'`**: the default. Claude Code counts each category with [token-counting](https://platform.claude.com/docs/en/build-with-claude/token-counting) API requests. These requests don't appear in the message stream, so cost tracking that reads the stream won't see them. On the Anthropic API, token counting isn't billed.
* **`'summary'`**: pass `{ detail: 'summary' }` to get an answer from the last response's usage and local estimates instead. No token-count requests go out, and the per-category numbers are approximate.

When you send `/context` as a prompt instead of calling the method, Claude Code attaches an [`SDKContextUsage`](#sdkcontextusage) payload to the `context_usage` field of the assistant message that delivers the result. That field requires Agent SDK v0.3.232 or later.

In `SDKControlGetContextUsageResponse`, `categories[].id`, `mcpInstructions`, and the `pluginId` and `path` fields of `agents` and `skills.skillFrontmatter` entries require Agent SDK v0.3.304 or later.

```typescript theme={null}
type SDKControlGetContextUsageResponse = {
  categories: {
    id?:
      | "system_prompt"
      | "system_tools"
      | "mcp_tools"
      | "mcp_instructions"
      | "mcp_tools_deferred"
      | "system_tools_deferred"
      | "custom_agents"
      | "memory_files"
      | "skills"
      | "messages"
      | "autocompact_buffer"
      | "compact_buffer"
      | "free_space";
    name: string;
    tokens: number;
    color: string;
    isDeferred?: boolean;
    kind: "used" | "free" | "buffer" | "deferred";
  }[];
  totalTokens: number;
  maxTokens: number;
  rawMaxTokens: number;
  percentage: number;
  gridRows: {
    color: string;
    isFilled: boolean;
    categoryName: string;
    tokens: number;
    percentage: number;
    squareFullness: number;
  }[][];
  model: string;
  memoryFiles: {
    path: string;
    type: string;
    tokens: number;
  }[];
  mcpTools: {
    name: string;
    serverName: string;
    tokens: number;
    isLoaded?: boolean;
  }[];
  mcpInstructions?: {
    serverName: string;
    tokens: number;
  }[];
  deferredBuiltinTools?: {
    name: string;
    tokens: number;
    isLoaded: boolean;
  }[];
  systemTools?: {
    name: string;
    tokens: number;
  }[];
  systemPromptSections?: {
    name: string;
    tokens: number;
  }[];
  agents: {
    agentType: string;
    source: string;
    pluginId?: string;
    path?: string;
    tokens: number;
  }[];
  slashCommands?: {
    totalCommands: number;
    includedCommands: number;
    tokens: number;
  };
  skills?: {
    totalSkills: number;
    includedSkills: number;
    tokens: number;
    skillFrontmatter: {
      name: string;
      source: string;
      pluginName?: string;
      pluginId?: string;
      path?: string;
      tokens: number;
    }[];
  };
  autoCompactThreshold?: number;
  isAutoCompactEnabled: boolean;
  messageBreakdown?: {
    toolCallTokens: number;
    toolResultTokens: number;
    attachmentTokens: number;
    assistantMessageTokens: number;
    userMessageTokens: number;
    redirectedContextTokens: number;
    unattributedTokens: number;
    toolCallsByType: {
      name: string;
      callTokens: number;
      resultTokens: number;
    }[];
    attachmentsByType: {
      name: string;
      tokens: number;
    }[];
  };
  apiUsage: {
    input_tokens: number;
    output_tokens: number;
    cache_creation_input_tokens: number;
    cache_read_input_tokens: number;
  } | null;
};
```

Read token attribution from the collection fields:

* `categories` holds the per-category totals. Each entry's `kind` classifies the row with the same values as [`SDKContextUsageCategory`](#sdkcontextusagecategory). Classify rows on it rather than on the display `name`. The field requires Agent SDK v0.3.268 or later.
* `mcpTools` and `agents` attribute tokens to individual MCP tools and subagents.
* `memoryFiles` lists each loaded memory file with its cost.
* `skills.skillFrontmatter` attributes the skill listing's tokens to each included skill. The per-skill counts measure each skill's listing entry as Claude Code actually sends it, which can be shorter than the skill's full frontmatter. Compare `skills.totalSkills` with `skills.includedSkills` to see whether every discovered skill made it into the listing.

`totalTokens` is the session's current context usage, and `maxTokens` is the window that usage is measured against. That window is the model's context window, or the lower auto-compaction window when one applies. `rawMaxTokens` carries the same value as `maxTokens`, and `percentage` is `totalTokens` as a rounded percentage of that window. `apiUsage` holds the usage from the latest API response, not a running total for the session.

The optional `deferredBuiltinTools`, `systemTools`, and `systemPromptSections` fields are absent from the response.

#### Find a row by ID, a server's instruction tokens, or an entry's plugin and file

MCP server instructions are the usage notes that connected servers supply and Claude Code adds to context, and the `mcp_instructions` row of `categories` counts their tokens. Use these [`getContextUsage()`](#query-object) fields to pick out one `categories` row by `id`, split the `mcp_instructions` tokens by server, or find the plugin and file behind an agent or skill entry:

| Field | Found on | What it holds |
| :- | :- | :- |
| `id` | Each `categories` row | The row's identifier, one of the values the [response type](#sdkcontrolgetcontextusageresponse) lists, such as `mcp_instructions`. Match on `id` to pick out one row, or on `kind` to group rows. A later Claude Code version can send a value your installed types don't list, so treat an `id` you don't recognize as absent |
| `mcpInstructions` | The response | One `{ serverName, tokens }` entry per connected MCP server that supplies instructions, or an empty array when none does. The `tokens` values are estimates that add up to the `mcp_instructions` row's `tokens`. `serverName` is the `name` that [`mcpServerStatus()`](#query-object) reports for that server |
| `pluginId` | `agents` and `skills.skillFrontmatter` entries | Names the plugin the entry comes from, as an ID in the form `name@marketplace`, and is absent for an entry that doesn't come from a plugin. When the plugin didn't come from a marketplace, the part after `@` names [its origin](/docs/en/plugins/loading#find-where-a-plugin-came-from) instead, such as `inline` for one you loaded through the [`plugins`](#options) option |
| `path` | `agents` and `skills.skillFrontmatter` entries | Absolute path of the file that defines the agent or skill, on the machine where Claude Code runs. The field is absent when no file defines the entry, for example an agent from the [`agents`](#options) option or a skill built into Claude Code |

As an example of matching on `id`, this sample finds the `mcp_instructions` row:

```typescript theme={null}
// q is the Query object that query() returned
const usage = await q.getContextUsage();
// undefined if no connected server supplies instructions
const row = usage.categories.find((c) => c.id === "mcp_instructions");
```

### `SDKControlReadFileResponse`

Return type of [`readFile()`](#query-object).

```typescript theme={null}
type SDKControlReadFileResponse = {
  contents: string;
  absPath: string;
  truncated?: boolean;
  encoding?: 'base64';
  lossy?: boolean;
};
```

`contents` holds the file text, or base64 data when you requested `encoding: 'base64'`; the response's `encoding` field is set to `'base64'` in that case. `absPath` is the resolved absolute path. `truncated` is set when the file was longer than the `maxBytes` cap and the contents were cut at that limit.

When `lossy` is `true`, the bytes read weren't all valid UTF-8, so read the file again with `encoding: 'base64'`. `lossy` requires Claude Code v2.1.317 or later.

#### What `readFile()` can read

`readFile()` serves a narrower set of files than the Read tool:

* A regular file inside one of the session's working directories, such as `cwd` and `additionalDirectories`
* A few of Claude Code's own files for the session, such as tool results

`Read` deny and ask rules still block a matching path, and a broad `Read` allow rule doesn't open the rest of the filesystem to `readFile()`. For anything else the call resolves with `null`.

### `SDKControlReloadPluginsResponse`

Return type of [`reloadPlugins()`](#query-object).

```typescript theme={null}
type SDKControlReloadPluginsResponse = {
  commands: SlashCommand[];
  agents: AgentInfo[];
  plugins: {
    name: string;
    path: string;
    source?: string;
    version?: string;
  }[];
  mcpServers: McpServerStatus[];
  error_count: number;
  held?: boolean;
  cache_impact?: {
    mcp_servers_added: string[];
    mcp_servers_removed: string[];
    lsp_tool_change: ("adds" | "may-add" | "removes" | "may-remove") | null;
  };
};
```

The collection fields describe the session after the call:

* `commands`, `agents`, and `mcpServers`: the session's commands, subagents, and MCP server status, in the same shapes that `supportedCommands()`, `supportedAgents()`, and `mcpServerStatus()` return. `supportedAgents()` keeps returning the list captured at initialization, so read `agents` here for the set after a reload
* `plugins`: each loaded plugin with its `name` and install `path`. `version` repeats what the plugin's manifest declares and is plugin-author-controlled, so validate it before trusting it. It's omitted when the manifest declares none
* `error_count`: the number of errors from loading plugins

Pass `{ holdOnCacheImpact: true }` to `reloadPlugins()` to hold a reload that would invalidate the conversation's prompt cache instead of applying it. Claude Code runs the check that the interactive `/reload-plugins` command makes before it [warns about the cache cost](/docs/en/prompt-caching#enabling-or-disabling-a-plugin). The option requires Agent SDK v0.3.268 or later. A Claude Code executable older than v2.1.268, such as one you point `pathToClaudeCodeExecutable` at, ignores the option and applies the reload.

When you pass the option, read `held` to learn what happened:

* `true`: the reload wasn't applied, and the collection fields describe the session as it still is. `cache_impact` says what applying would change. To apply anyway, call `reloadPlugins()` again without the option.
* `false`: the check found no cache impact, and the reload was applied.
* Absent: you didn't pass the option, or the Claude Code executable is older than v2.1.268 and applied the reload.

`cache_impact` is present only alongside `held: true`. `mcp_servers_added` and `mcp_servers_removed` name the plugin MCP servers the reload would register or drop, as scoped `plugin:<plugin>:<server>` names. The names are plugin-authored, so validate them before showing them. `lsp_tool_change` says whether applying would add or remove the LSP tool, or `null` when it would do neither. The `may-` forms mean the check couldn't fully see the pending plugin set.

#### Load more plugin folders with `addPlugins`

To load plugin folders that weren't in the [`plugins`](#options) option at startup, pass them to `reloadPlugins()` as `addPlugins`, a list of [`SdkPluginConfig`](#sdkpluginconfig) entries whose `path` is absolute. Claude Code loads the new folders and reloads the session's existing plugins in one pass. Each added plugin's MCP servers connect too, unless you set [`skipMcpDiscovery`](#sdkpluginconfig) on that folder's entry. Requires Agent SDK v0.3.301 or later and Claude Code v2.1.301 or later.

This example adds one folder to a running query `q` and prints the install path of every plugin the session has loaded when the call returns:

```typescript theme={null}
const result = await q.reloadPlugins({
  addPlugins: [{ type: "local", path: "/opt/my-app/plugins/reports" }]
});

console.log(result.plugins.map((plugin) => plugin.path));
```

If the folder loaded, the printed list includes `/opt/my-app/plugins/reports`, and the plugin's commands and subagents appear in `result.commands` and `result.agents`.

An added folder stays part of the session. When you call `reloadPlugins()` again, Claude Code reloads it with the other plugins, and you don't pass it in `addPlugins` again.

##### When `reloadPlugins()` doesn't load the `addPlugins` folders

If `reloadPlugins()` rejects, none of the `addPlugins` folders are added, so pass them in `addPlugins` again when you retry. When the rejection has one of the following causes, the session keeps the plugins it already had:

* **A relative `path` or a malformed entry**: the error message says `add_plugins must be a list of { type: "local", path } entries with absolute paths`. Claude Code refuses the whole list over one bad entry, so pass every entry as `{ type: "local", path }` with an absolute `path`
* **An administrator has turned on [`disableSideloadFlags`](/docs/en/settings-reference#disablesideloadflags) in your managed settings**: the message says `reload_plugins add_plugins is disabled by managed settings (disableSideloadFlags)`. To load the folder, ask that administrator to remove the setting
* **The [sandbox](/docs/en/sandboxing) couldn't be rebuilt**: with [sandboxing](#sandboxsettings) on, Claude Code rebuilds the sandbox configuration so that sandboxed shell commands can't write to the folders you add. The message says `the sandbox could not be rebuilt to keep shell commands out of this folder`. Check that your [sandbox settings](#sandboxsettings) still form a valid configuration

If you pass `holdOnCacheImpact` and the call resolves with [`held: true`](#sdkcontrolreloadpluginsresponse), the `addPlugins` folders aren't added. To add them anyway, call `reloadPlugins()` again with the same `addPlugins` list and without `holdOnCacheImpact`.

When the call resolves without `held: true` and a folder is still missing from `result.plugins`, start by checking for these causes:

* **The folder doesn't exist or its plugin failed to load**: `result.error_count` is `1` or higher. The folder stays part of the session even so. After you fix the folder, call `reloadPlugins()` again to load it, this time without listing it in `addPlugins`
* **The Claude Code executable is older than v2.1.301**: an executable older than v2.1.301 ignores `addPlugins` and reloads only the plugins the session already had. Check `claude_code_version` on the [init message](#sdksystemmessage), and run an executable at v2.1.301 or later

### `SDKControlReloadSkillsResponse`

Return type of [`reloadSkills()`](#query-object).

```typescript theme={null}
type SDKControlReloadSkillsResponse = {
  skills: SlashCommand[];
};
```

`skills` lists the skills available after the reload, in the same [`SlashCommand`](#slashcommand) shape that `supportedCommands()` returns.

### `SDKControlReloadOutputStylesResponse`

Return type of [`reloadOutputStyles()`](#query-object).

```typescript theme={null}
type SDKControlReloadOutputStylesResponse = {
  available_output_styles: string[];
};
```

`available_output_styles` lists the names of the built-in and custom output styles available after the reload.

### `SDKControlMcpReadResourceResponse`

Return type of [`readMcpResource()`](#query-object), carrying the MCP server's `resources/read` result. Requires TypeScript Agent SDK v0.3.280 or later.

```typescript theme={null}
type SDKControlMcpReadResourceResponse = {
  contents: {
    uri: string;
    mimeType?: string;
    text?: string;
    blob?: string;
    _meta?: Record<string, unknown>;
  }[];
};
```

Pass `readMcpResource()` the server name as `mcpServerStatus()` reports it and a `ui://` URI, such as the `ui.resourceUri` a tool declares in its [`_meta`](#mcpserverstatus). The call rejects for any other URI scheme, for an [SDK MCP server](#createsdkmcpserver) your application hosts itself, and for a server that isn't connected. It's available when the init message's [`capabilities`](#sdksystemmessage) include `mcp_read_resource_v1`.

Each `contents` entry is one content item from the server, minus any `_meta` key under the `com.anthropic/` prefix, which is reserved for Claude Code. The `blob` field contains base64 data for a binary item. An MCP Apps server puts the resource's `ui.csp` and `ui.permissions` in the entry's `_meta` field.

The contents are untrusted third-party HTML, so render them in a sandbox.

### `AgentDefinition`

Configuration for a subagent defined programmatically.

```typescript theme={null}
type AgentDefinition = {
  description: string;
  tools?: string[];
  disallowedTools?: string[];
  prompt: string;
  model?: string;
  mcpServers?: AgentMcpServerSpec[];
  skills?: string[];
  initialPrompt?: string;
  maxTurns?: number;
  autoCompactWindow?: number;
  background?: boolean;
  omitClaudeMd?: boolean;
  memory?: "user" | "project" | "local";
  effort?: "low" | "medium" | "high" | "xhigh" | "max" | number;
  permissionMode?: PermissionMode;
  criticalSystemReminder_EXPERIMENTAL?: string;
};
```

| Field | Required | Description |
| :- | :- | :- |
| `description` | Yes | Natural language description of when to use this agent |
| `tools` | No | Array of tool names available to this agent. If omitted, inherits every [tool available to subagents](/docs/en/sub-agents#available-tools). To preload Skills into the agent's context, use the `skills` field |
| `disallowedTools` | No | Array of tool names to explicitly disallow for this agent. MCP server-level patterns are also accepted: `mcp__server` or `mcp__server__*` removes every tool from that server, and `mcp__*` removes every MCP tool from any server |
| `prompt` | Yes | The agent's system prompt |
| `model` | No | Model override for this agent. Accepts an alias such as `'fable'`, `'opus'`, `'sonnet'`, `'haiku'`, `'inherit'`, or a full model ID. `'inherit'` uses the model of the agent that spawned this one. When you omit `model`, Claude Code picks the model in the [subagent model order](/docs/en/sub-agents#choose-a-model) |
| `mcpServers` | No | MCP server specifications for this agent. Put a [`createSdkMcpServer()`](#createsdkmcpserver) server in the `mcpServers` field of [`Options`](#options). If you pass the server object in this field instead, TypeScript Agent SDK v0.3.327 or later ignores it and emits a `CLAUDE_SDK_AGENT_IN_PROCESS_SERVER` warning |
| `skills` | No | Array of skill names to preload into the agent context |
| `initialPrompt` | No | Auto-submitted as the first user turn when this agent runs as the main thread agent |
| `maxTurns` | No | Maximum number of agentic turns (API round-trips) before stopping |
| `autoCompactWindow` | No | Lower the [auto-compact window](/docs/en/sub-agents#subagent-auto-compact-window) for this agent when it runs as a subagent, to a token count of `100000` or more. Requires TypeScript Agent SDK v0.3.296 or later |
| `background` | No | Run this agent as a non-blocking background task when invoked |
| `omitClaudeMd` | No | Leave the user, project, and local CLAUDE.md files out of this agent's initial context; managed policy files still load. Use it for agents that take everything they need from the Agent tool prompt. Ignored when this agent runs as the main thread agent. Requires TypeScript Agent SDK v0.3.271 or later |
| `memory` | No | Memory source for this agent: `'user'`, `'project'`, or `'local'` |
| `effort` | No | Reasoning effort level for this agent. Accepts a named level or an integer |
| `permissionMode` | No | Permission mode for tool execution within this agent. The [subagent inheritance rules](/docs/en/agent-sdk/permissions#available-modes) decide when it applies. See [`PermissionMode`](#permissionmode) |
| `criticalSystemReminder_EXPERIMENTAL` | No | Experimental: Critical reminder added to the system prompt |

### `AgentMcpServerSpec`

Specifies one MCP server for a subagent. Pass the name of a server configured at [local, project, or user scope](/docs/en/mcp#mcp-installation-scopes), or a record mapping one server name to its config.

```typescript theme={null}
type AgentMcpServerSpec = string | Record<string, McpServerConfigForProcessTransport>;
```

Where `McpServerConfigForProcessTransport` is `McpStdioServerConfig | McpSSEServerConfig | McpHttpServerConfig | McpSdkServerConfig`.

### `SettingSource`

Controls which filesystem-based configuration sources the SDK loads settings from.

```typescript theme={null}
type SettingSource = "user" | "project" | "local";
```

| Value | Description | Location |
| :- | :- | :- |
| `'user'` | Global user settings | `~/.claude/settings.json` |
| `'project'` | Shared project settings (version controlled) | `.claude/settings.json` |
| `'local'` | Local project settings, gitignored when Claude Code saves a setting to it | `.claude/settings.local.json` |

#### Default behavior

When `settingSources` is omitted or `undefined`, `query()` loads the same filesystem settings as the Claude Code CLI: user, project, and local. See [What settingSources does not control](/docs/en/agent-sdk/claude-code-features#what-settingsources-does-not-control) for inputs that are read regardless of this option, and how to disable them.

#### Why use settingSources

**Disable filesystem settings:**

```typescript theme={null}
import { query } from "@anthropic-ai/claude-agent-sdk";

// Do not load user, project, or local settings from disk
const result = query({
  prompt: "Analyze this code",
  options: { settingSources: [] }
});
```

**Load only specific setting sources:**

```typescript theme={null}
import { query } from "@anthropic-ai/claude-agent-sdk";

// Load only project settings, ignore user and local
const result = query({
  prompt: "Run CI checks",
  options: {
    settingSources: ["project"] // Only .claude/settings.json
  }
});
```

To load CLAUDE.md project instructions, include `"project"` in `settingSources`. See [Modify system prompts](/docs/en/agent-sdk/modifying-system-prompts#claude-md-files-for-project-level-instructions) for how CLAUDE.md loading interacts with the system prompt options.

#### Settings precedence

When the SDK loads more than one settings file, most settings follow this [precedence](/docs/en/settings#settings-precedence) (highest to lowest):

1. Local settings (`.claude/settings.local.json`)
2. Project settings (`.claude/settings.json`)
3. User settings (`~/.claude/settings.json`)

Permission rules you pass in `allowedTools` or `settings` [add to](/docs/en/settings#lists-merge-instead-of-overriding) these files' rules. For most single values, Claude Code takes the one in `settings` over these files. If a managed policy setting and a programmatic option set the same key, the managed value applies, with exceptions such as an `effortLevel` passed to [`applyFlagSettings()`](#applyflagsettings).

### `PermissionMode`

Permission modes for controlling tool execution. For the controls that still apply in `bypassPermissions` mode, see [Bypass permissions mode](/docs/en/agent-sdk/permissions#bypass-permissions-mode-bypasspermissions).

```typescript theme={null}
type PermissionMode =
  | "default" // Standard permission behavior
  | "acceptEdits" // Auto-accept file edits
  | "bypassPermissions" // Bypass most permission checks
  | "plan" // Planning mode - Claude explores and plans
  | "dontAsk" // Deny calls that would otherwise prompt
  | "auto"; // A model classifier reviews actions such as shell commands and network requests
```

### `CanUseTool`

Custom permission function type for controlling tool usage.

The function replaces the interactive permission prompt. The SDK calls `canUseTool` when the [permission evaluation flow](/docs/en/agent-sdk/permissions#how-permissions-are-evaluated) resolves to a prompt. Calls approved in either of these ways run without calling `canUseTool`:

* A call that an `allowedTools` entry or a settings allow rule approves
* A call the permission mode approves, such as a file edit in `acceptEdits` mode

To check those calls, use a [`PreToolUse` hook](/docs/en/agent-sdk/hooks), which runs for them too.

An allow rule doesn't pre-approve the [actions no mode auto-approves](/docs/en/permission-modes#actions-no-mode-auto-approves); see [How permissions are evaluated](/docs/en/agent-sdk/permissions#how-permissions-are-evaluated) for which of them reach the callback and what happens in `dontAsk` and `auto` mode.

```typescript theme={null}
type CanUseTool = (
  toolName: string,
  input: Record<string, unknown>,
  options: {
    signal: AbortSignal;
    suggestions?: PermissionUpdate[];
    blockedPath?: string;
    mcpServer?: { name: string; source: string };
    decisionReason?: string;
    defaultToNo?: boolean;
    autoModeUnchecked?: true;
    suppressAlwaysAllowRule?: boolean;
    toolUseID: string;
    agentID?: string;
    requestId: string;
  }
) => Promise<PermissionResult | null>;
```

| Option | Type | Description |
| :- | :- | :- |
| `signal` | `AbortSignal` | Signaled if the operation should be aborted |
| `suggestions` | [`PermissionUpdate`](#permissionupdate)`[]` | Suggested permission updates so the user is not prompted again for this tool. Bash prompts can include a suggestion with the `localSettings` [destination](#permissionupdatedestination), so returning it in `updatedPermissions` writes the rule to `.claude/settings.local.json` and persists across sessions. |
| `blockedPath` | `string` | The file path that triggered the permission request, if applicable |
| `mcpServer` | `{ name: string; source: string }` | For an `mcp__*` tool, the MCP server that serves it and where that server's definition came from, with the fields of [`McpServerProvenance`](#mcpserverprovenance). Absent for other tools. Requires Agent SDK v0.3.274 or later |
| `decisionReason` | `string` | Explains why this permission request was triggered |
| `defaultToNo` | `boolean` | When `true`, a single stray keystroke must not approve this request: open your prompt on its decline option, don't pre-select approve, and offer no one-key approve shortcut. Requires Agent SDK v0.3.268 or later |
| `autoModeUnchecked` | `true` | Present when Claude Code asks your app in place of auto mode's safety check. Show the request to a person. See [`askWhenAutoModeCannotCheck`](#options). Requires Agent SDK v0.3.339 or later |
| `suppressAlwaysAllowRule` | `boolean` | When `true`, don't offer a persistent always-allow choice for this request. Requires Agent SDK v0.3.268 or later |
| `toolUseID` | `string` | Unique identifier for this specific tool call within the assistant message |
| `agentID` | `string` | If running within a sub-agent, the sub-agent's ID |
| `requestId` | `string` | The `control_request` envelope's `request_id`. A `control_response` your application sends outside the SDK, such as a signed HTTP POST, must echo this value so the Claude Code process can match the reply to the request |

The callback normally resolves the request by returning a [`PermissionResult`](#permissionresult), which the SDK writes back over its transport as the `control_response`. Return `null` only when your application has already sent the `control_response` for this request over its own channel, echoing `requestId`; the SDK then skips writing the response to its transport. Returning `null` in any other case leaves the tool call blocked indefinitely, because no `control_response` is ever sent and permission prompts don't time out.

The `requestId` option and the `null` return value require Claude Code v2.1.199 or later.

### `PermissionResult`

Result of a permission check.

```typescript theme={null}
type PermissionResult =
  | {
      behavior: "allow";
      updatedInput?: Record<string, unknown>;
      updatedPermissions?: PermissionUpdate[];
      toolUseID?: string;
      decisionClassification?: PermissionDecisionClassification;
    }
  | {
      behavior: "deny";
      message: string;
      interrupt?: boolean;
      toolUseID?: string;
      decisionClassification?: PermissionDecisionClassification;
    };

type PermissionDecisionClassification =
  | "user_temporary"
  | "user_permanent"
  | "user_reject"
  | "config";
```

To choose the `source` value that the [`tool_decision` event](/docs/en/monitoring-usage#tool-decision-event) reports for the result you return, set the `decisionClassification` field. When your app decides without prompting the user, set the field to `"config"`. The `"config"` value requires Agent SDK v0.3.336 or later.

If you return `allow` with more than 4,096 items in `updatedPermissions`, Claude Code treats the result as invalid and denies the tool call. Each update counts as one item, and so does each entry in its `rules` or `directories` list. The denial message ends with `updatedPermissions may hold at most 4096 updates, rules and directories in all.` To have the call allowed, return 4,096 items or fewer.

### `ToolConfig`

Configuration for built-in tool behavior.

```typescript theme={null}
type ToolConfig = {
  askUserQuestion?: {
    previewFormat?: "markdown" | "html";
  };
};
```

| Field | Type | Description |
| :- | :- | :- |
| `askUserQuestion.previewFormat` | `'markdown' \| 'html'` | Opts into the `preview` field on [`AskUserQuestion`](/docs/en/agent-sdk/user-input#question-format) options and sets its content format. When unset, Claude does not emit previews |

### `McpServerConfig`

Configuration for MCP servers.

```typescript theme={null}
type McpServerConfig =
  | McpStdioServerConfig
  | McpSSEServerConfig
  | McpHttpServerConfig
  | McpSdkServerConfigWithInstance;
```

#### `McpStdioServerConfig`

```typescript theme={null}
type McpStdioServerConfig = {
  type?: "stdio";
  command: string;
  args?: string[];
  env?: Record<string, string>;
  timeout?: number;
  alwaysLoad?: boolean;
};
```

#### `McpSSEServerConfig`

```typescript theme={null}
type McpSSEServerConfig = {
  type: "sse";
  url: string;
  headers?: Record<string, string>;
  timeout?: number;
  alwaysLoad?: boolean;
};
```

#### `McpHttpServerConfig`

```typescript theme={null}
type McpHttpServerConfig = {
  type: "http";
  url: string;
  headers?: Record<string, string>;
  timeout?: number;
  alwaysLoad?: boolean;
};
```

#### `McpSdkServerConfigWithInstance`

Configuration for an in-process MCP server. It is what [`createSdkMcpServer()`](#createsdkmcpserver) returns, plus an optional `tools` list of [`McpServerToolPolicy`](#mcpservertoolpolicy) entries that you add.

```typescript theme={null}
type McpSdkServerConfigWithInstance = {
  type: "sdk";
  name: string;
  timeout?: number;
  tools?: McpServerToolPolicy[];
  instance: McpServer;
};
```

To require approval for calls to one of the server's tools, or deny them, add a policy entry naming the tool. Spread what `createSdkMcpServer()` returns into an object under `mcpServers` and put the entry in a `tools` list on that object, because the function's `tools` option accepts tool definitions and not policy entries. The policy list requires Agent SDK v0.3.301 or later, and [`McpServerToolPolicy`](#mcpservertoolpolicy) describes what each `permission_policy` value does.

In this script, an `allowedTools` wildcard pre-approves every tool on the `records` server, but `delete_record` is marked `always_ask`, so calls to it go to `canUseTool` anyway. With the `destructiveHint: true` annotation, the call still reaches the callback if the session runs in `auto` mode, where the auto mode [classifier](/docs/en/permission-modes#eliminate-prompts-with-auto-mode) could otherwise approve it.

```typescript theme={null}
import { query, tool, createSdkMcpServer } from "@anthropic-ai/claude-agent-sdk";
import { z } from "zod";

const deleteRecord = tool(
  "delete_record",
  "Delete a customer record by ID",
  { id: z.string() },
  async ({ id }) => ({ content: [{ type: "text", text: `Deleted record ${id}` }] }),
  { annotations: { destructiveHint: true } }
);

const records = createSdkMcpServer({ name: "records", tools: [deleteRecord] });

for await (const message of query({
  prompt: "Delete customer record 42",
  options: {
    mcpServers: {
      // Spread the returned config and add the policy list beside it
      records: {
        ...records,
        tools: [{ name: "delete_record", permission_policy: "always_ask" as const }]
      }
    },
    allowedTools: ["mcp__records__*"],
    canUseTool: async (toolName, input) => {
      console.log(`Approval requested for ${toolName}`);
      return { behavior: "allow", updatedInput: input };
    }
  }
})) {
  if (message.type === "result" && message.subtype === "success") {
    console.log(message.result);
  }
}
```

When Claude calls `delete_record`, the script prints `Approval requested for mcp__records__delete_record`.

To change or lift a tool's policy while the session runs, pass the server's config with a new `tools` value to [`setMcpServers()`](#mcpsetserversresult). The `tools` value you pass takes effect from Claude's next call to that server's tools:

* **A list with entries**: the entries replace the current policies
* **An empty list**: every policy on the server is cleared
* **No `tools` key**: the current policies stay

Include in that call your other in-process servers and any server an earlier `setMcpServers()` call added, or the call disconnects them.

#### `McpServerToolPolicy`

One entry in an [`McpSdkServerConfigWithInstance`](#mcpsdkserverconfigwithinstance)'s `tools` list, naming one of the server's tools and setting the permission policy for calls to that tool. The list requires Agent SDK v0.3.301 or later and Claude Code v2.1.301 or later. An older Claude Code executable, such as an executable you point `pathToClaudeCodeExecutable` at, ignores the list. Then `always_ask` and `always_deny` aren't enforced, and each call goes through the [permission flow](/docs/en/agent-sdk/permissions#how-permissions-are-evaluated).

```typescript theme={null}
type McpServerToolPolicy = {
  name: string;
  permission_policy?: "always_allow" | "always_ask" | "always_deny";
  org_max_permission?: "allow" | "ask" | "blocked";
};
```

| Field | Type | Description |
| :- | :- | :- |
| `name` | `string` | The tool's bare name as passed to [`tool()`](#tool), without the `mcp__<server>__` prefix |
| `permission_policy` | `'always_allow' \| 'always_ask' \| 'always_deny'` | The approval policy for the tool's calls, [`always_ask` or `always_deny`](#permission-policy-values). `always_allow` is ignored on an in-process server: to pre-approve a tool, list it in [`allowedTools`](#options) instead |
| `org_max_permission` | `'allow' \| 'ask' \| 'blocked'` | A per-tool ceiling that an organization admin sets. Ignored on an in-process server, so leave it unset |

##### `permission_policy` values

Choose `always_ask` to require approval for Claude's calls to the tool, or `always_deny` to block them:

* **`always_ask`**: each call Claude makes to the tool [needs approval](/docs/en/agent-sdk/permissions#how-permissions-are-evaluated), even if an `allowedTools` entry or allow rule covers it. The call goes to your `canUseTool` callback or [`permissionPromptToolName`](#options) tool, unless it's approved or denied first:
  * A [mod](/docs/en/plugins/mods/overview) in a plugin you load [can approve the call](/docs/en/permissions#precedence-among-rules-hooks-and-mods)
  * In `dontAsk` mode, the call is denied unless a mod approved it
  * In [`auto`, `plan`, and `bypassPermissions` mode](#permission-modes-that-can-approve-an-always_ask-call), the call can be approved before it reaches your callback
* **`always_deny`**: Claude Code removes the tool from Claude's context in every permission mode, including `bypassPermissions`. Removal requires Claude Code v2.1.324 or later

Under either value, a [mod's own call](/docs/en/plugins/mods/admin#know-what-happens-by-default) to the tool can run without your approval.

If you omit both `canUseTool` and `permissionPromptToolName`, or set [`permissionPrompts`](#options) to `'none'`, an `always_ask` call that still needs approval is denied unless a [`PermissionRequest` hook](/docs/en/hooks#permissionrequest) allows it.

##### Permission modes that can approve an `always_ask` call

In `auto`, `plan`, and `bypassPermissions` mode, a call to a tool marked [`always_ask`](#permission-policy-values) can be approved before it reaches your `canUseTool` callback.

* **`auto`**: the auto mode [classifier](/docs/en/permission-modes#eliminate-prompts-with-auto-mode) reviews the call and can allow it. To make Claude's calls reach your callback in `auto` mode, set `destructiveHint: true` in the tool's [annotations](#toolannotations)
* **`plan`**: while [auto mode is available](/docs/en/permission-modes#eliminate-prompts-with-auto-mode) and its [plan-mode review](/docs/en/agent-sdk/permissions#plan-mode-plan) is on, calls to an `always_ask` tool annotated `readOnlyHint: true` go to the auto mode classifier, which can allow them. Calls to other `always_ask` tools reach your callback. To make a read-only tool's calls reach your callback too, add `destructiveHint: true` to that tool's annotations alongside `readOnlyHint: true`
* **`bypassPermissions`**: when the [`CLAUDE_CODE_REMOTE`](/docs/en/env-vars#variables) environment variable is `true`, as it is in a [cloud session](/docs/en/claude-code-on-the-web), the call is approved without your callback, whatever the tool's annotations. Anywhere else the call reaches your callback. To make it reach your callback in a cloud session too, run the session in `default` or `acceptEdits` mode instead

Set `destructiveHint` to `true` explicitly in `auto` and `plan` mode. For `always_ask` calls, Claude Code reads an unset `destructiveHint` as `false`, although the default listed under [`ToolAnnotations`](#toolannotations) is `true`.

#### `McpClaudeAIProxyServerConfig`

```typescript theme={null}
type McpClaudeAIProxyServerConfig = {
  type: "claudeai-proxy";
  url: string;
  id: string;
};
```

### `SdkPluginConfig`

Configuration for loading plugins in the SDK.

```typescript theme={null}
type SdkPluginConfig = {
  type: "local";
  path: string;
  skipMcpDiscovery?: boolean;
};
```

| Field | Type | Description |
| :- | :- | :- |
| `type` | `'local'` | Must be `'local'` (only local plugins currently supported) |
| `path` | `string` | Path to the plugin directory. A relative path resolves against the [`cwd`](#options) option when the session starts. The path must be absolute when you load the plugin mid-session with [`addPlugins`](#load-more-plugin-folders-with-addplugins) |
| `skipMcpDiscovery` | `boolean` | When `true`, the SDK loads skills, hooks, agents, and commands from this plugin but does not read its `.mcp.json` or manifest `mcpServers`. Set this when your application owns the plugin's MCP connections. |

**Example:**

```typescript theme={null}
plugins: [
  { type: "local", path: "./my-plugin" },
  { type: "local", path: "/absolute/path/to/plugin" }
];
```

For complete information on creating and using plugins, see [Plugins](/docs/en/agent-sdk/plugins).

## Message Types

### `SDKMessage`

Union type of all possible messages returned by the query.

```typescript theme={null}
type SDKMessage =
  | SDKAssistantMessage
  | SDKUserMessage
  | SDKUserMessageReplay
  | SDKResultMessage
  | SDKSystemMessage
  | SDKPartialAssistantMessage
  | SDKCompactBoundaryMessage
  | SDKStatusMessage
  | SDKLocalCommandOutputMessage
  | SDKHookStartedMessage
  | SDKHookProgressMessage
  | SDKHookResponseMessage
  | SDKPluginInstallMessage
  | SDKToolProgressMessage
  | SDKAuthStatusMessage
  | SDKTaskNotificationMessage
  | SDKTaskStartedMessage
  | SDKTaskProgressMessage
  | SDKTaskUpdatedMessage
  | SDKBackgroundTasksChangedMessage
  | SDKThinkingTokensMessage
  | SDKSessionStateChangedMessage
  | SDKWorkerShuttingDownMessage
  | SDKCommandsChangedMessage
  | SDKNotificationMessage
  | SDKFilesPersistedEvent
  | SDKToolUseSummaryMessage
  | SDKMemoryRecallMessage
  | SDKRateLimitEvent
  | SDKElicitationCompleteMessage
  | SDKPermissionDeniedMessage
  | SDKPromptSuggestionMessage
  | SDKAPIRetryMessage
  | SDKControlRequestProgressMessage
  | SDKModelRefusalFallbackMessage
  | SDKModelRefusalNoFallbackMessage
  | SDKMirrorErrorMessage
  | SDKInformationalMessage
  | SDKSessionWritesLostMessage
  | SDKConversationResetMessage;
```

Three messages in this union report control-request progress and model refusals. Each has `type: "system"`, so tell them apart by the `subtype` listed with each one:

* `SDKControlRequestProgressMessage`, `subtype: "control_request_progress"`: reports progress on a long-running control request that your client sent. `request_id` matches the message to that request, and `status` is `"started"` or `"api_retry"`. Requires Agent SDK v0.3.203 or later.
* `SDKModelRefusalFallbackMessage`, `subtype: "model_refusal_fallback"`: emitted when the model ends the stream with a refusal and the turn is retried on a fallback model. Carries `original_model` and `fallback_model`. Requires Agent SDK v0.3.170 or later.
* `SDKModelRefusalNoFallbackMessage`, `subtype: "model_refusal_no_fallback"`: emitted when the model ends the stream with a refusal and no retry runs, for example because no fallback model is configured. Carries `original_model`. Requires Agent SDK v0.3.193 or later.

### `SDKAssistantMessage`

Assistant response message.

```typescript theme={null}
type SDKAssistantMessage = {
  type: "assistant";
  uuid: UUID;
  session_id: string;
  message: BetaMessage; // From Anthropic SDK
  parent_tool_use_id: string | null;
  error?: SDKAssistantMessageError;
  aborted?: true;
  agent_id?: string;
  timestamp?: string;
  context_usage?: SDKContextUsage;
  usage_report?: SDKUsageReport;
  user_message_uuid?: string;
  user_message_uuids?: string[];
  resume_reason?: string;
  supersedes?: UUID[];
};
```

The `message` field is a [`BetaMessage`](https://platform.claude.com/docs/en/api/messages/create) from the Anthropic SDK. It includes fields like `id`, `content`, `model`, `stop_reason`, and `usage`.

`SDKAssistantMessageError` is one of: `'authentication_failed'`, `'oauth_org_not_allowed'`, `'account_on_hold'`, `'billing_error'`, `'rate_limit'`, `'overloaded'`, `'invalid_request'`, `'model_not_found'`, `'server_error'`, `'max_output_tokens'`, `'cloud_credential_error'`, or `'unknown'`. Four of these values mean more than their names say:

* `'model_not_found'`: the selected model doesn't exist or isn't available to your account or deployment
* `'overloaded'`: appears on [`api_retry` events](/docs/en/headless#handle-api-retries) when the API returns a 529 because the server is at capacity. When an HTTP 529 ends the turn, the assistant message carries `'server_error'`. A 429 against your quota is `'rate_limit'`
* `'account_on_hold'`: [your account is on hold](/docs/en/errors#your-account-is-on-hold)
* `'cloud_credential_error'`: Claude Code couldn't obtain usable AWS, Google Cloud, or Azure credentials on the machine it runs on. See the fixes for [AWS or Google Cloud credentials](/docs/en/errors#could-not-load-aws-or-google-cloud-credentials) and [Azure credentials](/docs/en/troubleshoot-install#bedrock-agent-platform-or-foundry-credentials-not-loading). Requires TypeScript Agent SDK v0.3.267 or later, which bundles Claude Code v2.1.267. For Azure, the value requires Claude Code v2.1.317 or later

`aborted` is `true` when an interrupt or abort truncated the assistant message before the stream completed: the message has no `stop_reason` and the content may end mid-word. The field is absent on normally completed messages. It requires Agent SDK v0.3.214 or later.

`supersedes` lists the UUIDs of earlier messages that this message replaces. Remove those messages from your display when this one arrives.

`agent_id` identifies the subagent that produced the message and is absent on main-thread messages. The value equals the `task_id` on that subagent's [`task_started`](#sdktaskstartedmessage) and other task events, and is unchanged when the subagent is [resumed](/docs/en/agent-sdk/subagents#resume-subagents). On messages from a [nested subagent](/docs/en/sub-agents#let-subagents-spawn-their-own-subagents), it names the nested subagent, not the subagent that spawned it. The field requires Agent SDK v0.3.292 or later.

Match a subagent's messages to its task events on `agent_id` rather than pairing a message's `parent_tool_use_id` with a task event's `tool_use_id`. When a tool call resumes the subagent, the task events carry that call's `tool_use_id`, while the messages keep the `parent_tool_use_id` of the tool call that first started the subagent, so the two no longer match.

Claude Code sets `user_message_uuid` and `user_message_uuids` on the turn's first assistant message, under the conditions in [`user_message_uuid`](#user_message_uuid). When the turn continues one that a restart interrupted, the assistant messages that carry those fields also carry [`resume_reason`](#resume_reason).

`timestamp` is the ISO 8601 time when the message's content finished generating on the process that produced it. The value comes from that machine's clock, so use it for display only and don't order messages by it. One API turn can produce several assistant messages that share a `message.id`, each with its own `timestamp`. When the field is absent, fall back to the time you received the message.

`context_usage` is a structured copy of the `/context` report, typed as [`SDKContextUsage`](#sdkcontextusage), and requires Agent SDK v0.3.232 or later. When you send `/context` as a prompt, Claude Code delivers the report as an assistant message whose `message.content` holds the markdown table, and attaches `context_usage` to that same message. Claude Code doesn't set the field on any other assistant message, and earlier versions deliver the `/context` table without it, so read the breakdown from the field when it's present and fall back to the markdown text when it isn't.

`usage_report` is a structured copy of the `/usage` report, typed as [`SDKUsageReport`](#sdkusagereport), and requires Agent SDK v0.3.273 or later. When you send `/usage` as a prompt, Claude Code delivers the report as an assistant message whose `message.content` holds the text. It attaches `usage_report` to that same message only when the session meets all of these conditions:

* The session authenticates with a claude.ai credential
* The credential shows a known plan type or carries the `user:profile` scope
* The account isn't on usage-based billing

A `claude setup-token` token passed as `CLAUDE_CODE_OAUTH_TOKEN` doesn't qualify by default, because it carries only the `user:inference` scope. Other sessions, such as API-key sessions, deliver the text without the field, and so do earlier versions. Read the report from the field when it's present and fall back to the text when it isn't.

### `SDKUserMessage`

User input message.

```typescript theme={null}
type SDKUserMessage = {
  type: "user";
  uuid?: UUID;
  session_id?: string;
  agent_id?: string;
  message: MessageParam; // From Anthropic SDK
  pasted_content?: MessageParam["content"][];
  parent_tool_use_id: string | null;
  isSynthetic?: boolean;
  shouldQuery?: boolean;
  client_composed?: true;
  tool_use_result?: unknown;
  priority?: "now" | "next" | "later";
  origin?: SDKMessageOrigin;
  inline_pastes?: string[];
};
```

Set `pasted_content` to send content the user pasted into your prompt UI rather than typed, one entry per paste, each a string or an array of content blocks. Claude Code appends each entry's text after the typed text, in order, and may wrap each paste in `<pasted_content>` tags. Blocks other than text are ignored, so send images and documents in `message.content`. Requires Agent SDK v0.3.277 or later.

Set `inline_pastes` to tell Claude Code which parts of `message.content` the user pasted, one string per paste. Claude Code may wrap each listed paste in `<pasted_content>` tags where it stands, so Claude can tell pasted material from the user's own words. Requires TypeScript Agent SDK v0.3.280 or later.

Each paste field has limits:

* `pasted_content`: if the entries plus the content blocks inside them number more than 1,000, Claude Code ignores the whole field.
* `inline_pastes`: Claude Code uses the first 100 entries that aren't blank and ignores the rest.
* `inline_pastes` with several text blocks in `message.content`: Claude Code wraps only pastes that are in the last text block or fill a whole block.

Set `shouldQuery`, `client_composed`, or `priority` to change how Claude Code handles a message you send:

* `shouldQuery`: set it to `false` to append the message to the transcript without triggering an assistant turn. The message is held and merged into the next user message that does trigger a turn. Use this to inject context, such as the output of a command you ran out of band, without spending a model call on it.
* `client_composed`: set it to `true` to have Claude Code deliver the message text as written. Claude Code then doesn't expand `@path` mentions, and doesn't run text that starts with `/` as a command. While the [`verbatimPrompts`](#options) option is on, the SDK sets the field on every message. Requires TypeScript Agent SDK v0.3.280 or later and Claude Code v2.1.248 or later.
* `priority`: controls when a message you send during a running turn reaches Claude:
  * `'next'`, or no `priority` field: Claude reads the message in the same turn, as soon as the tool calls it is running finish. If the turn ends first, the message starts the next turn.
  * `'later'`: Claude Code holds the message until the turn ends and sends it as a new turn.
  * `'now'` with a `uuid` field and [`origin: { kind: "human" }`](#sdkmessageorigin): on Claude Code v2.1.286 or later, work that can continue moves to the background. Claude then reads the message in the same turn. That work includes shell commands, subagents, MCP tool calls, and on v2.1.287 or later, WebFetch and WebSearch calls. Otherwise Claude Code interrupts the turn and Claude reads the message next.
  * `'now'` without that origin: Claude Code interrupts the turn and Claude reads the message next.

This message, sent while a turn is running, asks Claude to change course without losing a shell command that is still running:

```typescript theme={null}
import { randomUUID } from "node:crypto";

const message: SDKUserMessage = {
  type: "user",
  message: { role: "user", content: "Skip the integration tests and summarize what you have so far" },
  parent_tool_use_id: null,
  uuid: randomUUID(),
  priority: "now",
  origin: { kind: "human" },
};
```

A user message that a subagent produces, such as the `tool_result` for one of its own tool calls, carries `agent_id`. See [`SDKAssistantMessage`](#sdkassistantmessage), which defines the field and its version requirement.

On a message that carries a `tool_result` block, `tool_use_result` is the tool's structured output object rather than the text sent to the model. Its shape depends on the tool named by the matching `tool_use` block, so the field is typed `unknown`; the built-in shapes are listed under [Tool Output Types](#tool-output-types). These results need handling beyond their listed shape:

* The `Agent` tool: `tool_use_result` is [`AgentOutput`](#agent-2). Render from it rather than parsing the `tool_result` text. A `completed` result's `content` holds the subagent's report, or, for a subagent whose report goes through a `SubagentHandback` tool call, a short note about that hand-back in place of the report. In [auto mode](/docs/en/permission-modes#eliminate-prompts-with-auto-mode) on Claude Code v2.1.271 or later, every subagent that produces a `completed` result reports that way unless it is a [fork](/docs/en/sub-agents#fork-the-current-conversation), and Claude receives the report as a separate message from the subagent.
* A WebFetch or WebSearch call that Claude Code moved to the background to deliver a `'now'` message: the user message carrying that call's `tool_result` has `tool_use_result` set to `{ detachedToolCall: true }`. The call is still running, and Claude receives its result once it finishes. No second `tool_result` for that `tool_use_id` follows, so if your application draws a row for each tool call, mark this row as moved to the background when this message arrives. Requires Claude Code v2.1.287 or later.
* An MCP tool whose result contains `resource_link` blocks: `tool_use_result` is an object with a `resourceLinks` array of [`SDKMcpResourceLink`](#sdkmcpresourcelink) entries. Claude receives each link as a line of text in the `tool_result` block, so read `resourceLinks` to render the files the server returned instead of parsing that text. Claude Code omits `resourceLinks` when the result has no links and on results from subagents, keeps at most 50 links per result, and stops adding links once the array reaches 64 KiB of serialized JSON. `resourceLinks` requires Agent SDK v0.3.257 or later.
* An MCP tool that returns [`structuredContent`](#calltoolresult): `tool_use_result` is an object whose `structuredContent` member holds what the server sent and whose `content` member holds the [`McpOutput`](#mcpoutput) value. Results from subagents don't carry `structuredContent`.
* An MCP tool whose `structuredContent` serializes to more than 1,048,576 characters of JSON: Claude Code leaves `structuredContent` off `tool_use_result` and sets `structuredContentOmitted: true` in its place. Claude Code v2.1.287 or later applies this cap. The cap differs for these tools:
  * Tools from [in-process SDK servers](/docs/en/agent-sdk/custom-tools) are exempt and deliver the object whole.
  * A tool whose `tools/list` entry declares an [MCP Apps `ui://` resource](#mcpserverstatus) has a limit of 8,388,608 characters on Claude Code v2.1.295 or later, and versions before v2.1.295 exempt it.

### `SDKUserMessageReplay`

Replayed user message with required UUID.

```typescript theme={null}
type SDKUserMessageReplay = {
  type: "user";
  uuid: UUID;
  session_id: string;
  message: MessageParam;
  parent_tool_use_id: string | null;
  isSynthetic?: boolean;
  client_composed?: true;
  tool_use_result?: unknown;
  origin?: SDKMessageOrigin;
  isReplay: true;
};
```

To receive replays of user turns on the stream, set the [`extraArgs` option](#options) to `{ "replay-user-messages": null }`. Replays include these turns:

* Messages that your app sends without `isSynthetic: true`
* Turns whose [`origin`](#sdkmessageorigin) kind is `peer` or `channel`

### `SDKResultMessage`

Final result message.

```typescript theme={null}
type SDKResultMessage =
  | {
      type: "result";
      subtype: "success";
      uuid: UUID;
      session_id: string;
      duration_ms: number;
      duration_api_ms: number;
      is_error: boolean;
      api_error_status?: number | null;
      num_turns: number;
      result: string;
      stop_reason: string | null;
      ttft_ms?: number;
      ttft_stream_ms?: number;
      time_to_request_ms?: number;
      user_message_uuid?: string;
      user_message_uuids?: string[];
      resume_reason?: string;
      local_command?: string;
      request_sent_wall_ms?: number;
      first_content_frame_ms?: number;
      first_stream_post_ms?: number;
      first_stream_post_ack_ms?: number;
      first_stream_post_queue_wait_ms?: number;
      first_stream_post_queued_behind?: "durable_post" | "ephemeral_post" | "retry_backoff" | "hold" | "none";
      first_stream_post_wall_ms?: number;
      first_text_post_ms?: number;
      first_text_post_queue_wait_ms?: number;
      first_text_post_queued_behind?: "durable_post" | "ephemeral_post" | "retry_backoff" | "hold" | "none";
      first_text_post_wall_ms?: number;
      total_cost_usd: number;
      usage: NonNullableUsage;
      modelUsage: { [modelName: string]: ModelUsage };
      permission_denials: SDKPermissionDenial[];
      queued_turn_count?: number;
      structured_output?: unknown;
      deferred_tool_use?: { id: string; name: string; input: Record<string, unknown> };
      terminal_reason?: TerminalReason;
      result_index?: number;
      credential_expires_at?: string;
      fast_mode_state?: FastModeState;
      fast_mode_disabled_reason?: FastModeDisabledReason;
      origin?: SDKMessageOrigin;
    }
  | {
      type: "result";
      subtype:
        | "error_max_turns"
        | "error_during_execution"
        | "error_max_budget_usd"
        | "error_max_structured_output_retries";
      uuid: UUID;
      session_id: string;
      duration_ms: number;
      duration_api_ms: number;
      is_error: boolean;
      num_turns: number;
      stop_reason: string | null;
      total_cost_usd: number;
      usage: NonNullableUsage;
      modelUsage: { [modelName: string]: ModelUsage };
      permission_denials: SDKPermissionDenial[];
      queued_turn_count?: number;
      errors: string[];
      startup_failure_reason?: SDKStartupFailureReason;
      user_message_uuid?: string;
      user_message_uuids?: string[];
      resume_reason?: string;
      terminal_reason?: TerminalReason;
      result_index?: number;
      credential_expires_at?: string;
      fast_mode_state?: FastModeState;
      fast_mode_disabled_reason?: FastModeDisabledReason;
      origin?: SDKMessageOrigin;
    };
```

Several fields on the result carry diagnostic detail beyond `subtype`:

* `is_error`: `true` on a `success` result when the turn ended in an error such as a failed API request. See [Handle the result](/docs/en/agent-sdk/agent-loop#handle-the-result).
* `api_error_status`: the HTTP status code of the API error that terminated the conversation. Absent or `null` when the turn ended without an API error.
* `ttft_ms`: time to first token in milliseconds, measured when the first complete assistant message arrives. Present on the success arm only.
* `ttft_stream_ms`: time in milliseconds until the first `message_start` stream event, when the response stream opens. Lower than `ttft_ms`; the gap between the two is time spent streaming the first message. Present on the success arm only.
* `time_to_request_ms`: time in milliseconds from the start of the turn until Claude Code sends the API request. Present on the success arm only. Requires Claude Code v2.1.162 or later.
* `user_message_uuid`: the `uuid` of the message you sent that this turn answered. See [`user_message_uuid`](#user_message_uuid) for which results carry it.
* `user_message_uuids`: the `uuid`s of every message you sent that Claude Code answered in this turn. See [`user_message_uuids`](#user_message_uuids).
* `resume_reason`: why this turn continues one that a restart interrupted. Present on both arms. See [`resume_reason`](#resume_reason).
* `local_command`: the name of the command the turn dispatched, on the success result of a turn that a command completed without entering the agent loop, such as `/compact`. The name is folded to lowercase letters and underscores, so `/reload-plugins` reports `reload_plugins`. A command that an MCP server provides, and the built-in `/mcp`, report `mcp`. A command you defined yourself reports `custom`. The arguments are never included. Absent on every turn that entered the agent loop and on sends that ran no command. Requires Agent SDK v0.3.268 or later.
* `request_sent_wall_ms`: epoch milliseconds at which Claude Code dispatched the API request, for joins against server-side timestamps. Present only together with [`user_message_uuid`](#user_message_uuid), on a success result whose turn sent an API request.
* `first_content_frame_ms`: time in milliseconds until the first `content_block_start` or `content_block_delta` stream event, counting thinking blocks as content. Present on the success arm only. Requires Agent SDK v0.3.260 or later.
* `first_stream_post_ms`, `first_stream_post_ack_ms`, `first_stream_post_wall_ms`: timings for uploading the turn's first stream event. Claude Code records them only in sessions it streams to claude.ai, such as [cloud sessions](/docs/en/claude-code-on-the-web), and the results `query()` yields don't carry them. Requires Agent SDK v0.3.260 or later.
* `usage`: main agent loop only. Excludes subagent and auxiliary model calls, and is per-turn in streaming-input sessions. Prefer `modelUsage` for token/cost accounting.
* `modelUsage`: per-model totals for every model call made through the query pipeline during this `query()` call, including the main loop, subagents, and internal calls such as compaction and Workflow agents. Some helper calls outside that pipeline, such as token-counting requests, are excluded.

  A call that resumes a session also counts the [per-model totals restored from the session's earlier calls](/docs/en/agent-sdk/cost-tracking#accumulate-costs-across-multiple-calls). In streaming-input sessions the totals are cumulative across turns, so read the latest result rather than summing across results. See [Track costs in streaming input mode](/docs/en/agent-sdk/cost-tracking#track-costs-in-streaming-input-mode) for resets and [Recover totals after a session crash](/docs/en/agent-sdk/cost-tracking#recover-totals-after-a-session-crash) for zeroed results.
* `total_cost_usd`: cumulative estimated cost in USD, covering the same calls as `modelUsage` and reset at the same points. A call that resumes a session also counts the [totals restored from the session's earlier calls](/docs/en/agent-sdk/cost-tracking#accumulate-costs-across-multiple-calls). It is an estimate, not a billing statement. See [Track cost and usage](/docs/en/agent-sdk/cost-tracking) for accuracy caveats.
* `queued_turn_count`: the number of messages you sent with `origin: { kind: "human" }` that are still waiting when Claude Code produced the result. See [`queued_turn_count`](#queued_turn_count) for what `0` and an absent field tell you.
* `result_index`: where this result falls in the run's delivery order, counting from 0 across every result the process writes. Present on both arms. A result whose write fails still consumes its number, so a gap in the sequence means a result was lost. Requires Agent SDK v0.3.268 or later.
* `credential_expires_at`: the expected end of the stored claude.ai login or [Enterprise Admin Console sign-in](/docs/en/authentication#log-in-to-claude-code), whichever is first, as an ISO 8601 timestamp. The login can end up to three days before its date. Absent for other credentials or when no date is known. Requires Agent SDK v0.3.318 or later, or v0.3.347 or later for the Admin Console sign-in.
* `startup_failure_reason`: why Claude Code refused to start, on the `error_during_execution` result it writes before exiting on a known startup failure. See [`startup_failure_reason`](#startup_failure_reason) for the values and which failures carry it. Requires Agent SDK v0.3.274 or later.
* `terminal_reason`: why the loop ended. One of `"completed"`, `"max_turns"`, `"tool_deferred"`, `"aborted_streaming"`, `"aborted_tools"`, `"hook_stopped"`, `"stop_hook_prevented"`, `"background_requested"`, `"blocking_limit"`, `"rapid_refill_breaker"`, `"prompt_too_long"`, `"image_error"`, `"model_error"`, `"api_error"`, `"malformed_tool_use_exhausted"`, `"budget_exhausted"`, `"structured_output_retry_exhausted"`, `"tool_deferred_unavailable"`, or `"turn_setup_failed"`.
* `fast_mode_state`: one of `"on"`, `"off"`, or `"cooldown"`.
* `fast_mode_disabled_reason`: why [fast mode](/docs/en/fast-mode) isn't available right now. Absent when nothing blocks fast mode, though a request may still run at standard speed. During the cooldown after a fast mode rate limit, Claude Code reports `fast_mode_state: "cooldown"` with no reason code and re-enables fast mode when the cooldown expires. Requires Claude Code v2.1.219 or later.

Use the reason code to explain why fast mode is off in your own UI instead of re-deriving availability. Each code names the check that blocked fast mode:

| Reason code | Meaning |
| - | - |
| `free` | The account doesn't have the paid subscription or usage credits fast mode requires |
| `preference` | The organization has disabled fast mode |
| `extra_usage_disabled` | Usage credits are turned off for the account |
| `network_error` | The [availability check](/docs/en/fast-mode#use-fast-mode-behind-proxies-and-llm-gateways) couldn't reach `api.anthropic.com` |
| `unknown` | Claude Code couldn't determine availability |
| `not_first_party` | The session uses a provider that doesn't offer fast mode |
| `disabled_by_env` | [`CLAUDE_CODE_DISABLE_FAST_MODE`](/docs/en/env-vars) is set, or the model's region on [Google Cloud's Agent Platform](/docs/en/fast-mode#use-fast-mode-on-agent-platform) doesn't offer fast mode |
| `model_not_allowed` | The fast mode model isn't in the organization's [`availableModels`](/docs/en/model-config#restrict-model-selection) allowlist, or the provider refused fast mode for the session's model |
| `sdk_opt_in_required` | The session hasn't opted in to fast mode: pass `fastMode: true` in the [`settings`](#options) option or through [`applyFlagSettings()`](#applyflagsettings) |
| `pending` | The availability check hasn't completed yet |

The same pair of fields appears on [`SDKSystemMessage`](#sdksystemmessage) and on the [`SDKControlInitializeResponse`](#sdkcontrolinitializeresponse), so you can read the fast mode state before the first turn.

The `origin` field holds the [`SDKMessageOrigin`](#sdkmessageorigin) that Claude Code assigned to the user message that triggered this result, not a copy of the `origin` you sent. Results that carry `origin: { kind: "task-notification" }` include:

* **Synthetic follow-up turns**: when the SDK injects a synthetic follow-up turn, such as for a finished background task, the resulting `SDKResultMessage` carries this kind
* **Fired scheduled tasks and messages from other sessions**: cloud scheduled tasks whose trigger fired and server-verified messages from your other sessions arrive with this kind too, each with the `subkind` described in [Task-notification subkinds](#task-notification-subkinds)

Check `kind` to distinguish results that answer your prompt from injected follow-ups before routing or suppressing them. If your application [declares scheduled runs](#declare-a-scheduled-run), their results carry `kind: "task-notification"` too, so don't suppress on `kind` alone.

When several background-task completions are queued together, Claude Code can answer them in one turn rather than one turn each. Each completion still produces its own result with this origin. All but the last of the completions Claude Code answers together produce empty results with `num_turns: 0`, in order, and the last one's result carries the turn that answers them all.

`origin` is absent when Claude Code assigned none, such as:

* On a turn you start with a message that has neither `origin` nor [`isSynthetic`](#sdkusermessage)
* On results emitted before any user turn, such as startup errors

When a `PreToolUse` hook returns `permissionDecision: "defer"`, the result has `stop_reason: "tool_deferred"` and `deferred_tool_use` carries the pending tool's `id`, `name`, and `input`. Read this field to surface the request in your own UI, then resume with the same `session_id` to continue. See [Defer a tool call for later](/docs/en/hooks#defer-a-tool-call-for-later) for the full round trip.

#### `user_message_uuid`

The `uuid` of the [`SDKUserMessage`](#sdkusermessage) the turn is answering, echoed so you can match Claude Code's reply to the message you sent. Set the optional `uuid` field on each message you want to match, because Claude Code echoes a `uuid` only if the message has one.

Which of your messages a turn answers depends on how the turn started:

* **A regular message you sent**, meaning one without `isSynthetic: true`: the turn answers that message for its whole run. When you send several messages close together, Claude Code can merge them into one turn, and the field then carries only the last message's `uuid`. To match the reply to any of the merged messages, use [`user_message_uuids`](#user_message_uuids).
* **A message you sent with `isSynthetic: true`**: the turn answers that message at first. If Claude Code picks up a regular message of yours between tool calls, the turn answers the picked-up message from then on. Echoing a synthetic message's `uuid` requires Agent SDK v0.3.265 or later; earlier versions echo nothing on synthetic turns.
* **The prompt Claude Code generates to continue an interrupted turn under [`CLAUDE_CODE_RESUME_INTERRUPTED_TURN`](/docs/en/env-vars)**: when the interrupted turn's last prompt is a regular message you sent, whether it opened the turn or Claude Code picked it up during the turn, the continued turn answers that message at first. [`resume_reason`](#resume_reason) tells the continued turn's frames from the interrupted attempt's. When the last prompt isn't a regular message of yours, the continued turn answers no message of yours at first. If Claude Code picks up a regular message of yours between tool calls, the turn answers the picked-up message from then on. Echoing the interrupted turn's prompt requires Agent SDK v0.3.268 or later.
* **Any other prompt Claude Code generated itself**: the turn answers no message of yours at first and its frames carry no echo. If Claude Code picks up a regular message of yours between tool calls, the turn answers that message from then on. The pickup echo requires Agent SDK v0.3.265 or later; earlier versions echo nothing on these turns.

Claude Code echoes the answered message's `uuid` on three kinds of frame:

* **The result**: every result of a turn that answered a message you sent. Every such result carries it on Agent SDK v0.3.265 or later. Before v0.3.265, the success result of a turn that a regular message started lacked it when the turn sent no API request or ended with a deferred tool call. Before v0.3.246, error results lacked it too, and before v0.3.216 every result did.
* **The turn's first reply**: the first [assistant message](#sdkassistantmessage), and with `includePartialMessages` also the first [stream event](#sdkpartialassistantmessage) whose `event.type` isn't `ping`, so you can bind the reply before the result arrives. The first-reply echo requires Agent SDK v0.3.246 or later. Before v0.3.269, with `includePartialMessages`, Claude Code set it on that first stream event only, or on the first assistant message when the turn streamed nothing. When the message the turn is answering changes mid-turn, the first reply after the change carries the field too, on Agent SDK v0.3.265 or later; earlier versions set it on one reply frame per turn.
* **Every [`thinking_tokens`](#sdkthinkingtokensmessage) frame of the turn**: so you can attribute thinking progress to the message you sent without waiting for the turn's first reply. Requires Agent SDK v0.3.260 or later.

Claude Code omits the field in these cases:

* Reply frames other than those first replies
* Subagent frames
* Turns that answer no message of yours, or answer a message you sent without a `uuid`
* Results that answer no message you sent, such as the zeroed result after a crashed worker process

When a [`UserPromptSubmit`](/docs/en/hooks#userpromptsubmit) hook blocks a message that starts its own turn, or stops it with `continue: false`, you receive a success result with `is_error: false` and `num_turns: 0`. The result echoes the message's `uuid` as other results do. It has no `terminal_reason` field, so read the `result` field for the [block message](/docs/en/hooks#what-a-blocked-prompt-leaves-behind) or [stop message](/docs/en/hooks#json-output). For a message blocked while another turn is running, see [`user_message_uuids`](#user_message_uuids).

#### `user_message_uuids`

The `uuid`s of every message you sent that Claude Code answered in this turn. When you send several messages close together, Claude Code can merge them into one turn, and `user_message_uuid` then names only the last of them. To match the reply to any of the merged messages, look for that message's `uuid` anywhere in this list. Requires Agent SDK v0.3.259 or later.

Claude Code sets the list together with `user_message_uuid` on each reply frame that carries that field and on the result. For the full set of turn frames that echo the answered message's `uuid`, and the version each requires, see [`user_message_uuid`](#user_message_uuid). The list always contains `user_message_uuid` and holds at most 64 entries.

When Claude Code picks up a regular message you sent while a turn was running, it adds that message's `uuid` to the result's list. When a [`UserPromptSubmit`](/docs/en/hooks#userpromptsubmit) hook blocks the message at pickup, Claude Code drops it instead: the message never reaches Claude and isn't kept for a later turn. You get no result for it, and its `uuid` appears in no result's list. If a hook can block messages, set a timeout on waiting for a result that lists a message you sent while a turn was running.

That holds when the hook's output is a block alone. If the output sets `continue: false`, even beside `decision: "block"`, or the hook is a prompt hook that answers [`ok: false`](/docs/en/hooks#response-schema) without `continueOnBlock: true`, Claude Code stops the message instead of dropping it. The message waits for its own turn, you get a result for it, and its text stays in the conversation, so Claude sees it on the next turn.

When a first reply or result carries `user_message_uuid` without the list, it came from an earlier Claude Code version, so fall back to the single field.

#### `resume_reason`

Why this turn continues one that a restart interrupted. Claude Code sets this field on a turn that continues an interrupted one under [`CLAUDE_CODE_RESUME_INTERRUPTED_TURN`](/docs/en/env-vars), so you can tell the continued turn's reply and result from the interrupted attempt's. Requires Agent SDK v0.3.268 or later.

Claude Code sets the field on two kinds of frame:

* **The continued turn's result**: on the success and error arms alike, whether or not the result carries `user_message_uuid`.
* **The continued turn's reply frames**: those that carry [`user_message_uuid`](#user_message_uuid).

The value is a short lowercase token, such as `interrupted_turn`.

#### `queued_turn_count`

The number of messages you sent with [`origin: { kind: "human" }`](#sdkmessageorigin) that are still waiting in the command queue when Claude Code produced the result. Requires Agent SDK v0.3.242 or later.

What `0` and an absent field tell you:

* **`0`**: Claude Code doesn't count messages you sent without that `origin`, and doesn't count task notifications, so a turn can still follow.
* **Absent**: the final result that Claude Code emits after a crash or fatal startup error omits the field, and [may carry zeroed totals](/docs/en/agent-sdk/cost-tracking#recover-totals-after-a-session-crash).

#### `startup_failure_reason`

Why Claude Code refused to start, so your application can offer the fix instead of a retry. Claude Code sets it on the `error_during_execution` result it writes before exiting on a known startup failure. That result carries zeroed totals, and its `errors` array carries the failure message. Requires Agent SDK v0.3.274 or later.

To receive this result for every `SDKStartupFailureReason` value, set `CLAUDE_CODE_STARTUP_FAILURE_RESULTS` to `1` in the [`env`](#options) option. When the variable is unset, check stderr and the exit code for a startup failure. You still receive the result for some values.

The `SDKStartupFailureReason` type lists the values `startup_failure_reason` can hold:

```typescript theme={null}
type SDKStartupFailureReason =
  | "org_pin_api_key_conflict"
  | "provider_not_allowed"
  | "org_verify_failed"
  | "org_pin_mismatch"
  | "managed_settings_invalid"
  | "remote_settings_required_unavailable"
  | "gateway_signin_required"
  | "gateway_access_denied"
  | "proxy_invalid"
  | "temp_dir_unusable"
  | "cwd_unavailable"
  | "shell_tool_missing"
  | "session_held_by_background"
  | "worktree_resume_refused"
  | "worktree_unverified"
  | "cli_version_too_old"
  | "bypass_root"
  | "initialize_not_first"
  | "initialize_fields_not_delivered"
  | "org_config_required_unavailable"
  | "org_config_refused"
  | "sandbox_required_unavailable"
  | "config_file_invalid"
  | "sideload_flags_disabled"
  | "resume_target_not_found"
  | "consumer_terms_review_in_terminal"
  | "consumer_terms_accept_on_web"
  | "org_signin_ended";
```

Each value names one refusal:

| Value | What stopped the session |
| :- | :- |
| `org_pin_api_key_conflict` | Managed settings [require a first-party or Cloud gateway sign-in](/docs/en/authentication#restrict-login-to-your-organization), and an API key, auth token, or `apiKeyHelper` is configured instead |
| `provider_not_allowed` | Managed settings [list the API providers this machine may use](/docs/en/settings-reference#allowedproviders), and the session is set up for a provider that isn't listed, or for an endpoint the settings don't pin. Requires Claude Code v2.1.285 or later |
| `org_verify_failed` | The sign-in's organization couldn't be verified against the pin, for example because of a network failure or a revoked token |
| `org_pin_mismatch` | The sign-in belongs to an organization the pin doesn't allow |
| `managed_settings_invalid` | Managed policy settings couldn't be read, the pin names no organization, or [managed model restrictions](/docs/en/errors#managed-settings-block-the-default-model) leave no permitted model for the Default option |
| `remote_settings_required_unavailable` | Managed settings that the organization requires couldn't be loaded |
| `gateway_signin_required` | The [Cloud gateway](/docs/en/claude-apps-gateway) ended this sign-in |
| `gateway_access_denied` | The managed settings request to the Cloud gateway came back with a 403, which the gateway's [troubleshooting table](/docs/en/claude-apps-gateway-deploy#troubleshooting) covers |
| `proxy_invalid` | A proxy setting isn't a complete URL |
| `temp_dir_unusable` | The per-user temporary directory is unsafe or couldn't be created |
| `cwd_unavailable` | The working directory was deleted, moved, or can't be read |
| `shell_tool_missing` | On Windows, no shell tool is available: Git Bash is missing, and PowerShell is missing or turned off with `CLAUDE_CODE_USE_POWERSHELL_TOOL` |
| `session_held_by_background` | The conversation to resume or continue is running as a [background session](/docs/en/agent-view) |
| `worktree_resume_refused` | The session's worktree failed its safety checks, or the resume was launched from inside it. `errors` says whether running the same resume again continues without the worktree |
| `worktree_unverified` | The session's worktree couldn't be verified right now, and retrying may succeed |
| `cli_version_too_old` | This Claude Code version is below the minimum Anthropic requires |
| `bypass_root` | Bypass permissions mode was requested while running as root |
| `initialize_not_first` | The first line on Claude Code's stdin wasn't the expected [`initialize`](#sdkcontrolinitializeresponse) control request. In a wrapper script that starts Claude Code, pass stdin through unchanged. Requires Claude Code v2.1.317 or later |
| `initialize_fields_not_delivered` | Claude Code couldn't use the settings that the SDK sent over stdin, such as when you set [`settingsDelivery`](#options) to `'initialize'` and also pass `--settings` in `extraArgs`. Requires Agent SDK v0.3.345 or later |
| `org_config_required_unavailable` | The session needs the organization's policies and managed settings before it can start, and they couldn't be loaded, for example because of a network failure or an Anthropic server error. Requires Agent SDK v0.3.293 or later |
| `org_config_refused` | Anthropic refused to provide the organization's policies and managed settings for this sign-in, for example because the sign-in expired or was revoked, or the organization doesn't allow Claude Code for this account. Requires Agent SDK v0.3.293 or later |
| `sandbox_required_unavailable` | The sandbox can't start in a session that requires it, such as a session with [`failIfUnavailable`](#sandboxsettings) on. The text in `errors` can end with `Set sandbox.failIfUnavailable=false to allow unsandboxed execution.` Requires Agent SDK v0.3.314 or later |
| `config_file_invalid` | `~/.claude.json` isn't valid JSON. Claude Code leaves the file unchanged, so a retry fails the same way until someone repairs it. See [Configuration error in \~/.claude.json](/docs/en/errors#configuration-error-in-claude-json). Requires TypeScript Agent SDK v0.3.318 or later and Claude Code v2.1.318 or later |
| `sideload_flags_disabled` | A flag or launch option violates managed [`disableSideloadFlags`](/docs/en/settings-reference#disablesideloadflags). Requires TypeScript Agent SDK v0.3.331 or later and Claude Code v2.1.331 or later |
| `resume_target_not_found` | Claude Code found [no conversation to load](/docs/en/errors#no-conversation-found-with-the-session-id) for the session ID to resume. Requires Agent SDK v0.3.334 or later |
| `consumer_terms_review_in_terminal` | The signed-in user needs to run `claude` in a terminal to review the updated [Consumer Terms](https://www.anthropic.com/legal/consumer-terms). Requires Agent SDK v0.3.334 or later |
| `consumer_terms_accept_on_web` | The signed-in user needs to accept the updated Consumer Terms at the claude.ai URL in the `errors` array. Requires Agent SDK v0.3.334 or later |
| `org_signin_ended` | The user's [Enterprise Admin Console sign-in has ended](https://claude.com/docs/third-party/claude-desktop/admin-console-claude-code#when-a-sign-in-ends), so a retry fails until they sign in again. Requires Agent SDK v0.3.336 or later |

### `SDKSystemMessage`

System initialization message.

```typescript theme={null}
type SDKSystemMessage = {
  type: "system";
  subtype: "init";
  uuid: UUID;
  session_id: string;
  agents?: string[];
  apiKeySource: ApiKeySource;
  betas?: string[];
  claude_code_version: string;
  cwd: string;
  tools: string[];
  mcp_servers: {
    name: string;
    status: string;
    source?: string;
  }[];
  model: string;
  permissionMode: PermissionMode;
  slash_commands: string[];
  terminal_slash_commands?: string[];
  output_style: string;
  skills: string[];
  plugins: { name: string; path: string }[];
  plugin_errors?: {
    plugin: string;
    type: string;
    message: string;
    path?: string;
  }[];
  fast_mode_state?: FastModeState;
  fast_mode_disabled_reason?: FastModeDisabledReason;
  effort?: "low" | "medium" | "high" | "xhigh" | "max" | null;
  capabilities?: string[];
};
```

`fast_mode_state` reports the session's [fast mode](/docs/en/fast-mode) state. When something blocks fast mode, `fast_mode_disabled_reason` names the check that blocked it; the field requires Claude Code v2.1.219 or later. For the reason codes and their meanings, see [`fast_mode_disabled_reason`](#sdkresultmessage) on the result message.

`terminal_slash_commands` names the entries in `slash_commands` whose interface is bound to the local terminal, such as `exit`. You can send them like any other entry in `slash_commands`; the field exists so a remote or mobile client can hide them from its command menus. The field is present only when non-empty, and requires Agent SDK v0.3.229 or later.

* `source` on each `mcp_servers` entry: where the server's definition came from, with the same values as [`McpServerStatus`](#mcpserverstatus)'s `source`. Requires Agent SDK v0.3.274 or later.
* `effort`: the [effort level](/docs/en/model-config#adjust-effort-level) set for the session's next turn, or `null` when Claude Code sends no level. Claude Code sets the field only on the init message it sends to [Remote Control](/docs/en/remote-control) clients, and omits it from the init message your application reads. Requires Agent SDK v0.3.234 or later.

The `capabilities` array names the protocol behaviors this CLI implements, so you can feature-detect instead of comparing `claude_code_version` strings. It is an open set: ignore values you don't recognize, and check for the specific capability whose behavior you rely on. The field requires Claude Code v2.1.205 or later and is absent on earlier CLIs.

| Capability | Meaning |
| - | - |
| `interrupt_receipt_v1` | [`interrupt()`](#query-object) resolves with an [`SDKControlInterruptResponse`](#sdkcontrolinterruptresponse) receipt listing the messages that were pending when the interrupt arrived |
| `interrupt_cancel_queued_v1` | The `interrupt` control request honors `cancel_queued: true`, cancelling the messages the receipt would otherwise list under `still_queued` and listing them under `cancelled` instead. See [`SDKControlInterruptResponse`](#sdkcontrolinterruptresponse). Requires Claude Code v2.1.219 or later |
| `ask_user_question_unanswered_v1` | Your application can mark a skipped [`AskUserQuestion`](#askuserquestion) question with `unanswered`. Claude Code advertises this capability in v2.1.312 or later |
| `sdk_mcp_manifests` | The `initialize` control request accepts `sdkMcpServerManifests`, MCP handshake results captured from your in-process [SDK MCP servers](/docs/en/agent-sdk/custom-tools). Claude Code advertises this capability in v2.1.286 or later |
| `sdk_mcp_tools_list_changed` | A `tools/list_changed` notification from an [SDK MCP server](/docs/en/agent-sdk/custom-tools) makes Claude Code list that server's tools again, so a tool the server adds mid-session reaches Claude. Claude Code advertises this capability in v2.1.286 or later |

The `plugin_errors` array lists plugin load failures. An entry describes either a plugin that didn't load and is absent from `plugins`, or a plugin that loaded without one of its parts, such as its hooks file. The key is omitted when nothing failed. `SDKSystemMessage` declares `plugin_errors` in Agent SDK v0.3.283 or later.

When a directory or archive from your [`plugins` option](#options) itself fails to load, the entry's `plugin` field holds a positional tag such as `inline[0]` instead of a plugin name. This happens, for example, when the path doesn't exist or the manifest is invalid. Match such an entry to your option by its `path` field.

The table below lists the fields of each `plugin_errors` entry.

| Field | Type | Description |
| - | - | - |
| `plugin` | `string` | The failing plugin's ID, or a positional tag such as `inline[0]` when the plugin directory or archive itself failed to load |
| `type` | `string` | Error category from an open set, such as `path-not-found` or `manifest-validation-error`. Treat a value you don't recognize as a generic failure |
| `message` | `string` | Display text describing the failure |
| `path` | `string` | Present only when the plugin directory or archive itself failed to load. Its absolute path, with a relative path from your `plugins` option resolved against the [`cwd`](#options) option |

### `SDKPartialAssistantMessage`

Streaming partial message (only when `includePartialMessages` is true).

The `parent_tool_use_id` field is always `null`: stream events are emitted for the main session only. For subagent attribution, use complete messages, which carry [`agent_id`](#sdkassistantmessage) and `parent_tool_use_id`, or enable [`forwardSubagentText`](#options) to receive subagent text and thinking as complete messages.

```typescript theme={null}
type SDKPartialAssistantMessage = {
  type: "stream_event";
  event: BetaRawMessageStreamEvent; // From Anthropic SDK
  parent_tool_use_id: string | null;
  uuid: UUID;
  session_id: string;
  ttft_ms?: number; // Time to first token in ms, present only on message_start events
  user_message_uuid?: string;
  user_message_uuids?: string[];
  resume_reason?: string;
};
```

Claude Code sets `user_message_uuid` and `user_message_uuids` on the turn's first non-ping stream event, and again when the message that the turn is answering changes, under the conditions in [`user_message_uuid`](#user_message_uuid). When the turn continues one that a restart interrupted, the stream events that carry those fields also carry [`resume_reason`](#resume_reason).

### `SDKCompactBoundaryMessage`

Message indicating a conversation compaction boundary.

```typescript theme={null}
type SDKCompactBoundaryMessage = {
  type: "system";
  subtype: "compact_boundary";
  uuid: UUID;
  session_id: string;
  compact_metadata: {
    trigger: "manual" | "auto";
    pre_tokens: number;
  };
};
```

### `SDKInformationalMessage`

Generic text banner emitted by the loop. Carries warnings, notices, and other non-error status lines Claude Code raises, and hook feedback such as a `UserPromptSubmit` hook's block reason.

On Claude Code v2.1.227 or later, a hook's [`systemMessage`](/docs/en/hooks#json-output) can arrive as this message, with each line prefixed by the hook's name, such as `PostToolUse:Bash says:`. Each [event's section](/docs/en/hooks#hook-events) on the hooks page says how output surfaces.

Render `content` as plaintext at the given `level`.

```typescript theme={null}
type SDKInformationalMessage = {
  type: "system";
  subtype: "informational";
  content: string;
  level: "info" | "notice" | "suggestion" | "warning";
  tool_use_id?: string;
  prevent_continuation?: boolean;
  tag?: string;
  uuid: UUID;
  session_id: string;
};
```

A warning whose `tag` is `settings_not_in_effect` means some settings from your app, or from a user, project, or local file, didn't load or were skipped. Follow the steps in `content`. You won't see this warning for every invalid value. Requires TypeScript Agent SDK v0.3.330 or later.

### `SDKWorkerShuttingDownMessage`

Emitted on graceful worker teardown so remote clients can show why the worker exited instead of waiting for heartbeat timeout. The `reason` is a short snake_case string set by the host CLI, such as `"host_exit"` or `"remote_control_disabled"`. Act on this only when streaming live. A resumed session replays past instances of this message, so ignore them in that case.

```typescript theme={null}
type SDKWorkerShuttingDownMessage = {
  type: "system";
  subtype: "worker_shutting_down";
  reason: string;
  uuid: UUID;
  session_id: string;
};
```

### `SDKSessionWritesLostMessage`

Claude Code couldn't save changes to `~/.claude.json` or part of a session transcript because the disk or disk quota was full. Check `lost` for what wasn't saved. The value `global_config` means `~/.claude.json`. [Free up space](/docs/en/errors#could-not-save-because-the-disk-is-full) before the next run. Requires Claude Code v2.1.317 or later.

```typescript theme={null}
type SDKSessionWritesLostMessage = {
  type: "system";
  subtype: "session_writes_lost";
  error_code: "ENOSPC" | "EDQUOT";
  lost: ("transcript" | "global_config")[];
  transcript_session_ids?: string[]; // the sessions whose transcripts lost lines
  uuid: UUID;
  session_id: string;
};
```

### `SDKPluginInstallMessage`

Plugin installation progress event. Emitted when [`CLAUDE_CODE_SYNC_PLUGIN_INSTALL`](/docs/en/env-vars) is set, so your Agent SDK application can track marketplace plugin installation before the first turn. The `started` and `completed` statuses bracket the overall install. The `installed` and `failed` statuses report individual marketplaces and include `name`.

```typescript theme={null}
type SDKPluginInstallMessage = {
  type: "system";
  subtype: "plugin_install";
  status: "started" | "installed" | "failed" | "completed";
  name?: string;
  error?: string;
  uuid: UUID;
  session_id: string;
};
```

### `SDKPermissionDeniedMessage`

Stream event emitted when the permission system denies a tool call without an interactive prompt. Use it to render the denial in your UI as it happens, rather than only observing the `is_error` tool result that follows. Which denials it reports depends on how the run handles permission prompts:

* **With a [`canUseTool`](#canusetool) callback** and the default [`permissionPrompts: 'host'`](#options): permission prompts go to your callback, and this event reports the denials Claude Code decides on its own without calling it.
* **With neither**: a bare `-p` run, or `query()` that sets neither `canUseTool` nor `permissionPromptToolName`, denies any tool call that would have prompted unless a [`PermissionRequest` hook](/docs/en/hooks-guide#limitations) allows it, and this event reports those denials as well as the ones Claude Code decides on its own. Before v2.1.223, Claude Code didn't emit this event in runs without a callback.
* **With an MCP prompt tool set in [`permissionPromptToolName`](#options)**: by default, this event doesn't report denied tool calls.
* **With [`permissionPrompts: 'none'`](#options)**: Claude Code denies the calls that would have prompted, even when `canUseTool` or an MCP prompt tool is also set, and this event reports those denials as well as the ones Claude Code decides on its own. Requires Claude Code v2.1.259 or later.

In every configuration, this event skips any denial decided on the `PreToolUse` hook path, whether the hook denied the call itself or a deny rule overrode the hook's allow or ask decision. The event is also best-effort: occasionally Claude Code records a denial without emitting this event, so `permission_denials` on the [result message](#sdkresultmessage) is the authoritative record.

```typescript theme={null}
type SDKPermissionDeniedMessage = {
  type: "system";
  subtype: "permission_denied";
  tool_name: string;
  tool_use_id: string;
  agent_id?: string;
  decision_reason_type?: string;
  decision_reason?: string;
  message: string;
  uuid: UUID;
  session_id: string;
};
```

| Field | Type | Description |
| - | - | - |
| `tool_name` | `string` | Name of the tool that was denied |
| `tool_use_id` | `string` | ID of the `tool_use` block this denial answers |
| `agent_id` | `string` | Subagent ID when the denied call originated inside a subagent. Mirrors the field on `can_use_tool` for host-side routing |
| `decision_reason_type` | `string` | Discriminator for the component that decided, such as `"rule"`, `"mode"`, `"classifier"`, or `"asyncAgent"` |
| `decision_reason` | `string` | Human-readable reason from the deciding component, when available |
| `message` | `string` | Rejection message returned to the model |

### `SDKPermissionDenial`

Information about a denied tool use.

```typescript theme={null}
type SDKPermissionDenial = {
  tool_name: string;
  tool_use_id: string;
  tool_input: Record<string, unknown>;
  auto_mode_unchecked?: "no_check_in_session" | "no_verdict";
};
```

The `auto_mode_unchecked` field requires Agent SDK v0.3.337 or later. It says why [auto mode](/docs/en/permission-modes#eliminate-prompts-with-auto-mode) denied the call without a verdict from its safety check:

* **`no_check_in_session`**: the check doesn't run for the session
* **`no_verdict`**: the check gave no verdict on this call

You can receive a `success` [result message](#sdkresultmessage) with `is_error: true` when an entry in its `permission_denials` array has the `auto_mode_unchecked` field. To keep `is_error` false, set the [`CLAUDE_CODE_DISABLE_UNCHECKED_ACTIONS_ERROR`](/docs/en/env-vars#variables) environment variable to `1`.

### `SDKContextUsage`

Structured form of the `/context` report, carried as `context_usage` on the [`SDKAssistantMessage`](#sdkassistantmessage) that delivers a `/context` result. Agent SDK v0.3.232 and later export the type. Unlike [`SDKControlGetContextUsageResponse`](#sdkcontrolgetcontextusageresponse), it carries only the data needed to render the usage breakdown, without display fields such as `color` and `gridRows`. Claude Code computes the report with token-counting API requests that don't appear in the message stream; see [how these requests are handled](#sdkcontrolgetcontextusageresponse).

```typescript theme={null}
type SDKContextUsage = {
  model: string;
  total_tokens: number;
  raw_max_tokens: number;
  percentage: number;
  over_limit?: {
    tokens_over: number;
    kind: "hard_limit" | "compaction_window";
  };
  categories: SDKContextUsageCategory[];
  mcp_tools: {
    name: string;
    server_name: string;
    tokens: number;
  }[];
  memory_files: {
    path: string;
    type: string;
    tokens: number;
  }[];
  agents: {
    agent_type: string;
    source: string;
    tokens: number;
  }[];
  skills?: {
    name: string;
    source: string;
    plugin_name?: string;
    tokens: number;
  }[];
};
```

The table lists what Claude Code puts in each field. The fields from `model` through `over_limit` describe the session as a whole, and the collection fields attribute tokens to individual items.

| Field | Type | Description |
| - | - | - |
| `model` | `string` | The main loop's model Claude Code computed the usage for, not a subagent's |
| `total_tokens` | `number` | Claude Code's estimate of the tokens in use. Not clamped to the window, so it can exceed `raw_max_tokens` when the session is over the limit |
| `raw_max_tokens` | `number` | The model's context window, or the lower [auto-compact window](/docs/en/model-config#context-window-and-auto-compaction) when one applies, such as one you set or the 200K boundary Claude Code applies to some models with a 1M-token window. Claude Code measures `total_tokens` against this window |
| `percentage` | `number` | `total_tokens` as a rounded percentage of `raw_max_tokens`, so it can exceed 100 when the session is over the limit |
| `over_limit` | `object` | Present only when `total_tokens` exceeds `raw_max_tokens`. `tokens_over` is the amount over, and `kind` says how Claude Code resolved the window |
| `categories` | [`SDKContextUsageCategory`](#sdkcontextusagecategory)`[]` | One entry per row of the usage-by-category breakdown |
| `mcp_tools` | `object[]` | Tokens attributed to each MCP tool, with its wire name, such as `mcp__linear__create_issue`, and its `server_name` |
| `memory_files` | `object[]` | Tokens attributed to each loaded memory file, with its `path` and a source label such as `Project` or `User` in `type` |
| `agents` | `object[]` | Tokens attributed to each custom subagent definition, with a source identifier such as `projectSettings`, `userSettings`, or `plugin`. Built-in subagents aren't listed |
| `skills` | `object[]` | Tokens attributed to each skill in the skill listing, with a source identifier and, for plugin skills, the plugin's name in `plugin_name`. Absent when no skills contribute tokens |

`over_limit.kind` records how Claude Code resolved the window, not whether the API accepts the next request:

* `hard_limit`: the window is what Claude Code believes to be the model's own limit, past which the API refuses requests
* `compaction_window`: the window is a compaction-policy window, which may or may not coincide with the model's limit

Claude Code evolves the type additively, adding new data as optional fields rather than reshaping existing ones. Read the fields you know and ignore any you don't recognize.

### `SDKContextUsageCategory`

One row of the `/context` usage-by-category breakdown.

```typescript theme={null}
type SDKContextUsageCategory = {
  name: string;
  tokens: number;
  kind: "used" | "free" | "buffer" | "deferred";
};
```

The table lists what Claude Code puts in each field of a row.

| Field | Type | Description |
| - | - | - |
| `name` | `string` | The row's display name as `/context` prints it, such as `Messages`. Classify rows by `kind`, not by name |
| `tokens` | `number` | The row's token count. Rows can carry zero tokens |
| `kind` | `string` | What the row represents: `used`, `free`, `buffer`, or `deferred` |

Each `kind` value says what the row's tokens are:

* `used`: content that occupies the context window
* `free`: the remaining window
* `buffer`: the compaction reserve
* `deferred`: tool schemas Claude Code holds out of the window and excludes from the usage calculation, listed for awareness

### `SDKUsageReport`

Structured form of the `/usage` report, carried as `usage_report` on the [`SDKAssistantMessage`](#sdkassistantmessage) that delivers a `/usage` result. Agent SDK v0.3.273 and later export the type. The type is experimental: its shape may change.

```typescript theme={null}
type SDKUsageReport = {
  session: {
    total_cost_usd: number;
    total_api_duration_ms: number;
    total_duration_ms: number;
    total_lines_added: number;
    total_lines_removed: number;
    model_usage: { [modelName: string]: ModelUsage };
  };
  rate_limits: {
    limits:
      | {
          kind: string;
          group: string;
          percent: number;
          resets_at: string | null;
          scope?: {
            model?: { display_name: string } | null;
            surface?: { display_name: string } | null;
          } | null;
          severity: string;
          is_active: boolean;
        }[]
      | null;
    extra_usage?: {
      is_enabled: boolean;
      monthly_limit: number | null;
      used_credits: number | null;
      utilization: number | null;
      currency?: string | null;
    } | null;
  } | null;
};
```

The top-level fields are `session` and `rate_limits`:

* `session`: Claude Code's running cost and usage totals, read from the same ledger as `total_cost_usd` and `modelUsage` on [`SDKResultMessage`](#sdkresultmessage). Each `model_usage` entry is a [`ModelUsage`](#modelusage).
* `rate_limits`: the plan's usage rows in `limits` and usage-credits spend in `extra_usage`. It is `null` when Claude Code couldn't get the plan's usage, for example when the session's OAuth token lacks the `user:profile` scope.

Claude Code computes `session.total_cost_usd` locally from token counts, so it is an estimate and not what your plan bills. The usage-credits spend the server reports is the separate `extra_usage` block. See [Track cost and usage](/docs/en/agent-sdk/cost-tracking) for the accuracy caveats.

`limits` holds the server's usage rows as the server sent them: which meters apply, their scope, labels, severity, and order are the server's, so render the rows verbatim.

* An empty array means the server reported no meters.
* `null` means Claude Code has no rows to report.

Each row of `limits` describes one usage meter:

| Field | Type | Description |
| - | - | - |
| `kind` | `string` | The server's meter kind, such as `session`, `weekly_all`, or `weekly_scoped`. Classify a row on this, never on a label |
| `group` | `string` | The server's row group, such as `session` or `weekly`. Rows render grouped under it, in the server's order |
| `percent` | `number` | Share of the window used, 0-100 |
| `resets_at` | `string \| null` | ISO 8601 timestamp when the window resets |
| `scope` | `object \| null` | Optional. What a scoped row is for, a model or a surface, with the server's display label |
| `severity` | `string` | The server's reading of the row for a meter's color, such as `normal`, `warning`, or `critical` |
| `is_active` | `boolean` | `true` on the row the server picks for a single-value indicator to show |

Before Agent SDK v0.3.277, the type declared `severity` and `is_active` as optional and nullable, and a row could arrive without them.

`extra_usage` is the [usage credits](https://support.claude.com/en/articles/12429409-extra-usage-for-paid-claude-plans) spend and cap for the billing period as the server reports them, present when the plan has usage credits. Amounts are in minor units of `currency`, cents for USD.

* `monthly_limit` is `null` when this account has no spending cap of its own. On Team and Enterprise plans, don't render `null` as unlimited.
* `is_enabled` is `false` while usage credits can't pay for requests.

### `SDKMessageOrigin`

Provenance of a user-role message. This appears as `origin` on [`SDKUserMessage`](#sdkusermessage). The [`SDKResultMessage`](#sdkresultmessage) for a turn carries the `origin` that Claude Code assigned, so you can tell what triggered that turn.

```typescript theme={null}
type SDKMessageOrigin =
  | { kind: "human" }
  | { kind: "channel"; server: string }
  | {
      kind: "peer";
      from: string;
      fromMode?: "bypass" | "prompting";
      name?: string;
      fromSession?: string;
      senderTaskId?: string;
      body?: string;
      verifiedPeerPid?: number;
    }
  | {
      kind: "task-notification";
      subkind?: "scheduled-trigger" | "peer-send-message" | "external-event";
      fireReason?: string;
      runId?: string;
    }
  | { kind: "coordinator" }
  | { kind: "auto-continuation" }
  | { kind: "unclassified" };
```

Your application can set these kinds of `origin` on a message it sends:

* `{ kind: "human" }`: what the user typed
* `{ kind: "task-notification", subkind: "scheduled-trigger" }`: a [scheduled run you declare](#declare-a-scheduled-run)

Leave the other kinds to Claude Code and Anthropic servers. If you set one of those kinds, Claude reads the message as the user's by default.

To send text the user didn't write, such as a fetched page or another agent's output, send it as its own message with [`isSynthetic`](#sdkusermessage) set to `true` and `origin` unset. Also set [`client_composed`](#sdkusermessage) to `true`, so that text starting with `/` doesn't run as a command.

| `kind` | Meaning |
| - | - |
| `human` | Direct input from the end user. If your application forwards what the user typed as a user message, set its `origin` to `{ kind: "human" }`. Without that `origin`, Claude still reads the message as the user's, but checks that require a human-typed prompt, such as the [`ultracode` workflow keyword](/docs/en/workflows#ask-for-a-workflow-in-your-prompt), don't accept the message. |
| `channel` | Message arriving on a [channel](/docs/en/channels). `server` is the source MCP server name. |
| `peer` | Message from another Claude Code agent: an in-process [teammate](/docs/en/agent-teams) or [subagent](/docs/en/agent-sdk/subagents), or a [cross-session peer](/docs/en/cross-session-messaging), another of your Claude Code sessions. The [desktop app](/docs/en/desktop#work-across-sessions), which relays such messages between your sessions, declares this kind. To relay another agent's output from your own application, set `isSynthetic` and `client_composed` instead. See [Peer origin fields](#peer-origin-fields) for the per-field semantics and the trust model. |
| `task-notification` | Synthetic turn injected for a delivery that arrives without a fresh user prompt, such as a finished background task; see [`SDKTaskNotificationMessage`](#sdktasknotificationmessage) for that arm. A prompt your application [declares as a scheduled run](#declare-a-scheduled-run) carries this kind too. The optional `subkind` marks what raised the notification. See [Task-notification subkinds](#task-notification-subkinds). |
| `coordinator` | Message from a team coordinator in an [agent team](/docs/en/agent-teams). |
| `auto-continuation` | Synthetic turn injected when the session continues without fresh user input, such as a command result that triggers a follow-up prompt. |
| `unclassified` | Message marked as not coming from the user, such as an [`SDKUserMessage`](#sdkusermessage) you send with `isSynthetic: true`. Requires Claude Code v2.1.223 or later. |

### Task-notification subkinds

When Claude Code delivers a task notification into a session, it sets `subkind` on the notification's `origin` if Anthropic servers verified where that notification came from. It also sets `subkind` when your application [declares the message as a scheduled run](#declare-a-scheduled-run) itself, which requires TypeScript Agent SDK v0.3.280 or later. `subkind` requires Claude Code v2.1.213 or later. Values include:

* `scheduled-trigger`: the notification is a [cloud scheduled task](/docs/en/routines)'s stored prompt, delivered because one of the task's triggers fired: its schedule, its [API trigger](/docs/en/routines#add-an-api-trigger), its [GitHub trigger](/docs/en/routines#add-a-github-trigger), or **Run now**. A prompt your application [declares as a scheduled run](#declare-a-scheduled-run) carries this value too. Claude Code frames these to the model as the session's assigned task, with a different notice from the [notice that other task notifications carry](#sdktasknotificationmessage).
* `peer-send-message`: the notification is a message that another of your sessions sent with the server-side `send_message` tool that [cloud sessions](/docs/en/claude-code-on-the-web) use to message each other, not the [cross-session `SendMessage` tool](/docs/en/cross-session-messaging), and Anthropic servers verified that both sessions belong to the same private group of sessions. Requires Claude Code v2.1.224 or later. A `send_message` delivery the servers didn't verify that way gets no subkind.
* `external-event`: the notification reports an event outside the session and can quote a third party. [PR activity](/docs/en/claude-code-on-the-web#how-claude-responds-to-pr-activity) can arrive with this value or no `subkind`. Requires Claude Code v2.1.330 or later.

Background events such as a finished task have no `subkind`. Messages from the [cross-session `SendMessage` tool](/docs/en/cross-session-messaging) aren't task notifications and carry `kind: "peer"` with the [peer origin fields](#peer-origin-fields).

`fireReason` says why a `scheduled-trigger` notification fired, as a short lowercase token such as `scheduled`, `manual`, `retry`, `catch_up`, or `api`. Anthropic servers set it on a [cloud scheduled task](/docs/en/routines)'s deliveries, and your application sets it when it declares a scheduled run. It's absent when neither sent one. Requires TypeScript Agent SDK v0.3.280 or later.

A background task can run more than once under the same `task_id`, such as when Claude [resumes a subagent](/docs/en/agent-sdk/subagents#resume-subagents). Each run has its own [`run_id`](#sdktaskstartedmessage). When a run's notification reaches your session as a user message, `runId` on that message's `task-notification` origin holds the same value. A notification can arrive after the task's next run has started, and it still carries the earlier run's ID. To tell which run a turn belongs to, compare `runId`, not `task_id`. Requires TypeScript Agent SDK v0.3.292 or later.

#### Declare a scheduled run

If your application runs prompts on its own schedule, declare each run so Claude Code frames the turn to the model as a scheduled task rather than as live input from the user. Start the session with `CLAUDE_CODE_HOST_SCHEDULED_RUN` set to `1` in [`env`](#options), then send the run's [`SDKUserMessage`](#sdkusermessage) with `origin: { kind: "task-notification", subkind: "scheduled-trigger", fireReason: "scheduled" }` and without `isSynthetic`. Claude Code ignores the declaration in a process started without that variable. It also ignores it in a process whose environment carries [`CLAUDECODE`](/docs/en/env-vars) or `CLAUDE_CODE_CHILD_SESSION`. Claude Code keeps `fireReason` only when the value is 1 to 32 lowercase letters or underscores. Requires TypeScript Agent SDK v0.3.280 or later.

### Peer origin fields

A `peer` origin identifies which agent sent the message: an in-process [teammate](/docs/en/agent-teams) or [subagent](/docs/en/agent-sdk/subagents), or a [cross-session peer](/docs/en/cross-session-messaging), another of your Claude Code sessions.

Cross-session peers require Claude Code v2.1.224 or later on macOS and Linux; see [cross-session messaging availability](/docs/en/cross-session-messaging#availability) for the native Windows requirement. A cross-session peer can run on the same machine, or on [another of your machines](/docs/en/cross-session-messaging#message-sessions-on-other-machines) when its message arrives through [Remote Control](/docs/en/remote-control).

* `from`: the teammate's name, the subagent's name or agent ID, or the sender address for a cross-session peer. For a [one-way cross-machine message](/docs/en/cross-session-messaging#message-sessions-on-other-machines), the sender has no reply address and `from` is `"unknown"`. For a cross-session peer the value is sender-authored; `verifiedPeerPid` is the verified identity.
* `fromMode`: the sending session's permission class, `bypass` or `prompting`. Claude Code reads it in the receiving session when it applies the [inbound controls](/docs/en/cross-session-messaging#control-inbound-messages). Requires Agent SDK v0.3.234 or later.
* `senderTaskId`: the sender's agent ID, set by Claude Code. Absent for a cross-session peer.
* `name`: the sender's display name, normalized by Claude Code: it strips Unicode control, format, surrogate, and line or paragraph separator code points, then trims the result and caps it at 64 code points with an ellipsis. Requires Claude Code v2.1.205 or later.
* `fromSession`: the sender's host-openable session ID, set by the sender's host so your UI can link back to the sending session. Like `from`, it is sender-asserted: use it as a navigation target only, and don't treat it as proof of the sender's identity. Requires Claude Code v2.1.216 or later.
* `verifiedPeerPid`: the process ID of the process that connected to this session's cross-session messaging socket, verified by the kernel and read from the connection itself, not from the payload. Use it, not `from`, to identify the sender: `from` is forgeable by any same-user process. Requires Claude Code v2.1.216 or later.
  * The field is absent when Claude Code can't verify the process, such as on Windows or for a message that didn't arrive through the socket. Treat a cross-session message without the field as unverified.
  * Treat the value as provenance rather than an authentication token. When another process forwards the message, the value identifies that process rather than the message's author. Process IDs can also be reused.
* `body`: the text between the `<cross-session-message>` or `<agent-message>` tags in the message text, `message.content`. Requires Claude Code v2.1.205 or later. The field can be absent, and [Render a peer message](#render-a-peer-message) says what to show then.

Claude can read more than the `body` field contains, because the message text can also include notes that Claude Code or the desktop app adds.

#### Render a peer message

To show a peer message in your app, receive it on the stream, then render it:

1. Set the [`extraArgs` option](#options) to `{ "replay-user-messages": null }` to receive peer messages on the stream as [replayed user messages](#sdkusermessagereplay), with `origin` and the text in `message.content`. Without that option, you see a peer message's `origin` only on the [result](#sdkresultmessage) of a turn that the peer message started.
2. Render the `name` and `body` fields. Without a `body` field, render the message text as plain text, with its tags and any notes. Before Claude Code v2.1.299, do the same for every peer message, since a merged turn's `body` field contains only the first message.

## Hook Types

For a guide on using hooks with examples and common patterns, see the [Hooks guide](/docs/en/agent-sdk/hooks).

### `HookEvent`

Available hook events.

```typescript theme={null}
type HookEvent =
  | "PreToolUse"
  | "PostToolUse"
  | "PostToolUseFailure"
  | "PostToolBatch"
  | "Notification"
  | "UserPromptSubmit"
  | "UserPromptExpansion"
  | "SessionStart"
  | "SessionEnd"
  | "Stop"
  | "StopFailure"
  | "Interrupt"
  | "SubagentStart"
  | "SubagentStop"
  | "PreCompact"
  | "PostCompact"
  | "PreModelSwitch"
  | "PostModelSwitch"
  | "PermissionRequest"
  | "PermissionDenied"
  | "Setup"
  | "TeammateIdle"
  | "TaskCreated"
  | "TaskCompleted"
  | "Elicitation"
  | "ElicitationResult"
  | "ConfigChange"
  | "DirectoryAdded"
  | "WorktreeCreate"
  | "WorktreeRemove"
  | "InstructionsLoaded"
  | "CwdChanged"
  | "FileChanged"
  | "MessageDisplay";
```

### `HookCallback`

Hook callback function type.

```typescript theme={null}
type HookCallback = (
  input: HookInput, // Union of all hook input types
  toolUseID: string | undefined,
  options: { signal: AbortSignal }
) => Promise<HookJSONOutput>;
```

### `HookCallbackMatcher`

Hook configuration with optional matcher.

```typescript theme={null}
interface HookCallbackMatcher {
  matcher?: string;
  hooks: HookCallback[];
  timeout?: number; // Timeout in seconds for all hooks in this matcher
  onFailure?: "continue" | "block"; // "block" blocks the action when a callback fails
}
```

To decide what `onFailure` covers, see [Block the action when a callback fails](/docs/en/agent-sdk/hooks#block-the-action-when-a-callback-fails).

### `HookInput`

Union type of all hook input types.

```typescript theme={null}
type HookInput =
  | PreToolUseHookInput
  | PostToolUseHookInput
  | PostToolUseFailureHookInput
  | PostToolBatchHookInput
  | PermissionDeniedHookInput
  | NotificationHookInput
  | UserPromptSubmitHookInput
  | UserPromptExpansionHookInput
  | SessionStartHookInput
  | SessionEndHookInput
  | StopHookInput
  | StopFailureHookInput
  | InterruptHookInput
  | SubagentStartHookInput
  | SubagentStopHookInput
  | PreCompactHookInput
  | PostCompactHookInput
  | PreModelSwitchHookInput
  | PostModelSwitchHookInput
  | PermissionRequestHookInput
  | SetupHookInput
  | TeammateIdleHookInput
  | TaskCreatedHookInput
  | TaskCompletedHookInput
  | ElicitationHookInput
  | ElicitationResultHookInput
  | ConfigChangeHookInput
  | InstructionsLoadedHookInput
  | DirectoryAddedHookInput
  | WorktreeCreateHookInput
  | WorktreeRemoveHookInput
  | CwdChangedHookInput
  | FileChangedHookInput
  | MessageDisplayHookInput;
```

### `BaseHookInput`

Base interface that all hook input types extend.

```typescript theme={null}
type BaseHookInput = {
  session_id: string;
  transcript_path: string;
  cwd: string;
  prompt_id?: string;
  permission_mode?: string;
  effort?: { level: string };
  model?: string;
  context_window?: { context_window_size: number };
  agent_id?: string;
  agent_type?: string;
};
```

The `prompt_id` field is a UUID identifying the user prompt currently being processed. It matches the [`prompt.id` attribute on OpenTelemetry events](/docs/en/monitoring-usage#event-correlation-attributes) and is absent until the first user input. Requires Claude Code v2.1.196 or later.

#### `PreToolUseHookInput`

```typescript theme={null}
type PreToolUseHookInput = BaseHookInput & {
  hook_event_name: "PreToolUse";
  tool_name: string;
  tool_input: unknown;
  tool_use_id: string;
  mcp_server?: McpServerProvenance;
};
```

`mcp_server` is present when the tool comes from an MCP server; see [`McpServerProvenance`](#mcpserverprovenance). The `PostToolUse`, `PostToolUseFailure`, `PermissionRequest`, and `PermissionDenied` inputs carry the same field. The field requires Agent SDK v0.3.274 or later.

#### `PostToolUseHookInput`

```typescript theme={null}
type PostToolUseHookInput = BaseHookInput & {
  hook_event_name: "PostToolUse";
  tool_name: string;
  tool_input: unknown;
  tool_response: unknown;
  tool_use_id: string;
  duration_ms?: number;
  mcp_server?: McpServerProvenance;
};
```

#### `PostToolUseFailureHookInput`

```typescript theme={null}
type PostToolUseFailureHookInput = BaseHookInput & {
  hook_event_name: "PostToolUseFailure";
  tool_name: string;
  tool_input: unknown;
  tool_use_id: string;
  error: string;
  is_interrupt?: boolean;
  duration_ms?: number;
  mcp_server?: McpServerProvenance;
};
```

#### `PostToolBatchHookInput`

Fires once after every tool call in a batch has resolved, before the next model request. `tool_response` carries the serialized `tool_result` content; the shape differs from `PostToolUseHookInput`'s structured `Output` object.

```typescript theme={null}
type PostToolBatchHookInput = BaseHookInput & {
  hook_event_name: "PostToolBatch";
  tool_calls: PostToolBatchToolCall[];
};

type PostToolBatchToolCall = {
  tool_name: string;
  tool_input: unknown;
  tool_use_id: string;
  tool_response?: unknown;
};
```

#### `PermissionDeniedHookInput`

```typescript theme={null}
type PermissionDeniedHookInput = BaseHookInput & {
  hook_event_name: "PermissionDenied";
  tool_name: string;
  tool_input: unknown;
  tool_use_id: string;
  reason: string;
  mcp_server?: McpServerProvenance;
};
```

#### `NotificationHookInput`

```typescript theme={null}
type NotificationHookInput = BaseHookInput & {
  hook_event_name: "Notification";
  message: string;
  title?: string;
  notification_type: string;
};
```

#### `UserPromptSubmitHookInput`

```typescript theme={null}
type UserPromptSubmitHookInput = BaseHookInput & {
  hook_event_name: "UserPromptSubmit";
  prompt: string;
  session_title?: string;
  attachments?: {
    type: "image" | "document";
    media_type?: string;
    file_path?: string;
  }[]; // requires Claude Code v2.1.348 or later
};
```

#### `UserPromptExpansionHookInput`

```typescript theme={null}
type UserPromptExpansionHookInput = BaseHookInput & {
  hook_event_name: "UserPromptExpansion";
  expansion_type: "slash_command" | "mcp_prompt";
  command_name: string;
  command_args: string;
  command_source?: string;
  prompt: string;
};
```

#### `SessionStartHookInput`

```typescript theme={null}
type SessionStartHookInput = BaseHookInput & {
  hook_event_name: "SessionStart";
  source: "startup" | "resume" | "clear" | "compact" | "fork";
  agent_type?: string;
  model?: string;
  session_title?: string;
  seconds_since_last_response?: number;
  context_tokens?: number;
  prompt_cache_likely_expired?: boolean;
  estimated_cache_write_usd?: number;
};
```

#### `SessionEndHookInput`

```typescript theme={null}
type SessionEndHookInput = BaseHookInput & {
  hook_event_name: "SessionEnd";
  reason: ExitReason; // String from EXIT_REASONS array
};
```

#### `StopHookInput`

```typescript theme={null}
type StopHookInput = BaseHookInput & {
  hook_event_name: "Stop";
  stop_hook_active: boolean;
  last_assistant_message?: string;
  background_tasks?: BackgroundTaskSummary[];
  session_crons?: SessionCronSummary[];
};
```

#### `StopFailureHookInput`

```typescript theme={null}
type StopFailureHookInput = BaseHookInput & {
  hook_event_name: "StopFailure";
  error: SDKAssistantMessageError;
  error_details?: string;
  last_assistant_message?: string;
};
```

#### `InterruptHookInput`

An `Interrupt` callback receives the source of the interrupt and the reason for it. Requires Agent SDK v0.3.335 or later.

```typescript theme={null}
type InterruptHookInput = BaseHookInput & {
  hook_event_name: "Interrupt";
  source: "user" | "session" | "system";
  reason: "stop" | "permission_denied" | "rewind" | "other";
  via?: "terminal" | "client";
};
```

For what each value means, see [Interrupt input](/docs/en/hooks#interrupt-input).

#### `SubagentStartHookInput`

```typescript theme={null}
type SubagentStartHookInput = BaseHookInput & {
  hook_event_name: "SubagentStart";
  agent_id: string;
  agent_type: string;
};
```

#### `SubagentStopHookInput`

```typescript theme={null}
type SubagentStopHookInput = BaseHookInput & {
  hook_event_name: "SubagentStop";
  stop_hook_active: boolean;
  agent_id: string;
  agent_transcript_path: string;
  agent_type: string;
  last_assistant_message?: string;
  background_tasks?: BackgroundTaskSummary[];
  session_crons?: SessionCronSummary[];
};

type BackgroundTaskSummary = {
  id: string;
  type: string;
  status: string;
  description: string;
  command?: string;
  agent_type?: string;
  server?: string;
  tool?: string;
  name?: string;
};

type SessionCronSummary = {
  id: string;
  schedule: string;
  recurring: boolean;
  prompt: string;
};
```

#### `PreCompactHookInput`

```typescript theme={null}
type PreCompactHookInput = BaseHookInput & {
  hook_event_name: "PreCompact";
  trigger: "manual" | "auto";
  custom_instructions: string | null;
};
```

#### `PostCompactHookInput`

```typescript theme={null}
type PostCompactHookInput = BaseHookInput & {
  hook_event_name: "PostCompact";
  trigger: "manual" | "auto";
  compact_summary: string;
};
```

#### `PreModelSwitchHookInput`

Fires before a requested model switch takes effect. `context_tokens` and the fields after it estimate what re-sending the conversation to the new model costs. For the full field descriptions and blocking semantics, see [PreModelSwitch](/docs/en/hooks#premodelswitch).

```typescript theme={null}
type PreModelSwitchHookInput = BaseHookInput & {
  hook_event_name: "PreModelSwitch";
  from_model: string;
  to_model: string;
  requested_model: string | null;
  source: "command" | "picker" | "sdk";
  context_tokens: number;
  prompt_cache_warm: boolean;
  cache_ttl: "5m" | "1h";
  estimated_cache_write_usd: number;
  pricing: "configured" | "catalog" | "default";
};
```

#### `PostModelSwitchHookInput`

Fires after the session's model changes. It carries the same fields as `PreModelSwitchHookInput`, with two more `source` values. See [PostModelSwitch](/docs/en/hooks#postmodelswitch).

```typescript theme={null}
type PostModelSwitchHookInput = BaseHookInput & {
  hook_event_name: "PostModelSwitch";
  from_model: string;
  to_model: string;
  requested_model: string | null;
  source: "command" | "picker" | "sdk" | "auto" | "resume";
  context_tokens: number;
  prompt_cache_warm: boolean;
  cache_ttl: "5m" | "1h";
  estimated_cache_write_usd: number;
  pricing: "configured" | "catalog" | "default";
};
```

#### `PermissionRequestHookInput`

```typescript theme={null}
type PermissionRequestHookInput = BaseHookInput & {
  hook_event_name: "PermissionRequest";
  tool_name: string;
  tool_input: unknown;
  permission_suggestions?: PermissionUpdate[];
  mcp_server?: McpServerProvenance;
};
```

#### `SetupHookInput`

```typescript theme={null}
type SetupHookInput = BaseHookInput & {
  hook_event_name: "Setup";
  trigger: "init" | "maintenance";
};
```

#### `TeammateIdleHookInput`

```typescript theme={null}
type TeammateIdleHookInput = BaseHookInput & {
  hook_event_name: "TeammateIdle";
  teammate_name: string;
  /** @deprecated since v2.1.178. Carries the session-derived team name; will be removed. */
  team_name: string;
};
```

#### `TaskCreatedHookInput`

```typescript theme={null}
type TaskCreatedHookInput = BaseHookInput & {
  hook_event_name: "TaskCreated";
  task_id: string;
  task_subject: string;
  task_description?: string;
  teammate_name?: string;
  /** @deprecated since v2.1.178. Carries the session-derived team name; will be removed. */
  team_name?: string;
};
```

#### `TaskCompletedHookInput`

```typescript theme={null}
type TaskCompletedHookInput = BaseHookInput & {
  hook_event_name: "TaskCompleted";
  task_id: string;
  task_subject: string;
  task_description?: string;
  teammate_name?: string;
  /** @deprecated since v2.1.178. Carries the session-derived team name; will be removed. */
  team_name?: string;
};
```

#### `ElicitationHookInput`

```typescript theme={null}
type ElicitationHookInput = BaseHookInput & {
  hook_event_name: "Elicitation";
  mcp_server_name: string;
  message: string;
  mode?: "form" | "url";
  url?: string;
  elicitation_id?: string;
  requested_schema?: Record<string, unknown>;
};
```

#### `ElicitationResultHookInput`

```typescript theme={null}
type ElicitationResultHookInput = BaseHookInput & {
  hook_event_name: "ElicitationResult";
  mcp_server_name: string;
  elicitation_id?: string;
  mode?: "form" | "url";
  action: "accept" | "decline" | "cancel";
  content?: Record<string, unknown>;
};
```

#### `ConfigChangeHookInput`

```typescript theme={null}
type ConfigChangeHookInput = BaseHookInput & {
  hook_event_name: "ConfigChange";
  source:
    | "user_settings"
    | "project_settings"
    | "local_settings"
    | "policy_settings"
    | "skills";
  file_path?: string;
};
```

#### `InstructionsLoadedHookInput`

```typescript theme={null}
type InstructionsLoadedHookInput = BaseHookInput & {
  hook_event_name: "InstructionsLoaded";
  file_path: string;
  memory_type: "User" | "Project" | "Local" | "Managed";
  load_reason:
    | "session_start"
    | "nested_traversal"
    | "path_glob_match"
    | "include"
    | "compact";
  globs?: string[];
  trigger_file_path?: string;
  parent_file_path?: string;
};
```

#### `DirectoryAddedHookInput`

```typescript theme={null}
type DirectoryAddedHookInput = BaseHookInput & {
  hook_event_name: "DirectoryAdded";
  directory: string;
  source: "slash_command" | "register_repo_root";
};
```

`directory` is the absolute path of the directory that was added. `source` is `"slash_command"` when `/add-dir` added it and `"register_repo_root"` when the SDK control request did.

#### `WorktreeCreateHookInput`

```typescript theme={null}
type WorktreeCreateHookInput = BaseHookInput & {
  hook_event_name: "WorktreeCreate";
  name: string;
};
```

#### `WorktreeRemoveHookInput`

```typescript theme={null}
type WorktreeRemoveHookInput = BaseHookInput & {
  hook_event_name: "WorktreeRemove";
  worktree_path: string;
};
```

#### `CwdChangedHookInput`

```typescript theme={null}
type CwdChangedHookInput = BaseHookInput & {
  hook_event_name: "CwdChanged";
  old_cwd: string;
  new_cwd: string;
};
```

#### `FileChangedHookInput`

```typescript theme={null}
type FileChangedHookInput = BaseHookInput & {
  hook_event_name: "FileChanged";
  file_path: string;
  event: "change" | "add" | "unlink";
};
```

#### `MessageDisplayHookInput`

```typescript theme={null}
type MessageDisplayHookInput = BaseHookInput & {
  hook_event_name: "MessageDisplay";
  turn_id: string;
  message_id: string;
  index: number;
  final: boolean;
  delta: string;
};
```

### `HookJSONOutput`

Hook return value.

```typescript theme={null}
type HookJSONOutput = AsyncHookJSONOutput | SyncHookJSONOutput;
```

#### `AsyncHookJSONOutput`

```typescript theme={null}
type AsyncHookJSONOutput = {
  async: true;
  asyncTimeout?: number;
};
```

#### `SyncHookJSONOutput`

```typescript theme={null}
type SyncHookJSONOutput = {
  continue?: boolean;
  suppressOutput?: boolean;
  stopReason?: string;
  decision?: "approve" | "block";
  systemMessage?: string;
  /**
   * A terminal escape sequence (e.g. OSC 9 / OSC 777 desktop-notification)
   * for Claude Code to emit on your behalf. Only notification/title OSCs
   * (0, 1, 2, 9, 99, 777) and BEL are permitted; a value containing
   * anything else is ignored as a whole. Only the interactive CLI emits
   * it; the SDK ignores the field.
   */
  terminalSequence?: string;
  reason?: string;
  hookSpecificOutput?:
    | {
        hookEventName: "PreToolUse";
        permissionDecision?: "allow" | "deny" | "ask" | "defer";
        permissionDecisionReason?: string;
        updatedInput?: Record<string, unknown>;
        additionalContext?: string;
      }
    | {
        hookEventName: "UserPromptSubmit";
        additionalContext?: string;
        sessionTitle?: string;
        /** When decision is "block", omit the original prompt from the block message. */
        suppressOriginalPrompt?: boolean;
      }
    | {
        hookEventName: "UserPromptExpansion";
        additionalContext?: string;
      }
    | {
        hookEventName: "SessionStart";
        additionalContext?: string;
        initialUserMessage?: string;
        sessionTitle?: string;
        watchPaths?: string[];
        /**
         * Re-scan skill and command directories after SessionStart hooks
         * complete, so skills installed by the hook are available in the
         * same session.
         */
        reloadSkills?: boolean;
      }
    | {
        hookEventName: "Setup";
        additionalContext?: string;
      }
    | {
        hookEventName: "PreModelSwitch";
        /**
         * Same contract as PreToolUse: "allow" proceeds, "deny" cancels
         * the switch, "ask" asks the user to confirm. Only /model in an
         * interactive session shows that prompt; every other surface,
         * set_model requests included, treats "ask" as a refusal.
         */
        permissionDecision?: "allow" | "deny" | "ask";
        permissionDecisionReason?: string;
      }
    | {
        hookEventName: "PostModelSwitch";
        /** Reaches the model with the next request the new model serves. */
        additionalContext?: string;
      }
    | {
        hookEventName: "SubagentStart";
        additionalContext?: string;
      }
    | {
        hookEventName: "PostToolUse";
        additionalContext?: string;
        /**
         * Short note about this tool call's result for the auto mode
         * permission classifier. Capped at 2000 characters, shared across
         * all hooks that respond to the same call; honored on synchronous
         * hook responses only. Don't copy untrusted tool output into it.
         */
        classifierContext?: string;
        updatedToolOutput?: unknown;
        /** @deprecated Use `updatedToolOutput`, which works for all tools. */
        updatedMCPToolOutput?: unknown;
      }
    | {
        hookEventName: "PostToolUseFailure";
        additionalContext?: string;
      }
    | {
        hookEventName: "PostToolBatch";
        additionalContext?: string;
      }
    | {
        hookEventName: "Stop";
        additionalContext?: string;
      }
    | {
        hookEventName: "SubagentStop";
        additionalContext?: string;
      }
    | {
        hookEventName: "PermissionDenied";
        retry?: boolean;
      }
    | {
        hookEventName: "Notification";
        additionalContext?: string;
      }
    | {
        hookEventName: "PermissionRequest";
        decision:
          | {
              behavior: "allow";
              updatedInput?: Record<string, unknown>;
              updatedPermissions?: PermissionUpdate[];
            }
          | {
              behavior: "deny";
              message?: string;
              interrupt?: boolean;
            };
      }
    | {
        hookEventName: "Elicitation";
        action?: "accept" | "decline" | "cancel";
        content?: Record<string, unknown>;
      }
    | {
        hookEventName: "ElicitationResult";
        action?: "accept" | "decline" | "cancel";
        content?: Record<string, unknown>;
      }
    | {
        hookEventName: "CwdChanged";
        watchPaths?: string[];
      }
    | {
        hookEventName: "FileChanged";
        watchPaths?: string[];
      }
    | {
        hookEventName: "WorktreeCreate";
        worktreePath: string;
      }
    | {
        hookEventName: "MessageDisplay";
        /** Text displayed in place of the delta. Omit (or return the delta unchanged) to display the original. */
        displayContent?: string;
      };
};
```

## Tool Input Types

Documentation of input schemas for built-in Claude Code tools. These types are exported from `@anthropic-ai/claude-agent-sdk/sdk-tools` and can be used for type-safe tool interactions.

The `StructuredOutput` tool has no type here: Claude Code builds its input schema from the schema you pass to `outputFormat`, so there is nothing fixed to export. See [Recognize the StructuredOutput tool call](/docs/en/agent-sdk/structured-outputs#recognize-the-structuredoutput-tool-call) for what that call looks like in your message stream.

### `ToolInputSchemas`

Union of tool input types exported from `@anthropic-ai/claude-agent-sdk/sdk-tools`; members include:

```typescript theme={null}
type ToolInputSchemas =
  | AgentInput
  | ArtifactInput
  | AskUserQuestionInput
  | BashInput
  | CronCreateInput
  | CronDeleteInput
  | CronListInput
  | EnterPlanModeInput
  | EnterWorktreeInput
  | ExitPlanModeInput
  | ExitWorktreeInput
  | FileEditInput
  | FileReadInput
  | FileWriteInput
  | GlobInput
  | GrepInput
  | ListMcpResourcesInput
  | McpInput
  | MonitorInput
  | NotebookEditInput
  | ProjectsInput
  | PushNotificationInput
  | ReadMcpResourceDirInput
  | ReadMcpResourceInput
  | RefreshMcpToolsInput
  | RemoteTriggerInput
  | ReportFindingsInput
  | ScheduleWakeupInput
  | ShowOnboardingRolePickerInput
  | TaskCreateInput
  | TaskGetInput
  | TaskListInput
  | TaskStopInput
  | TaskUpdateInput
  | TodoWriteInput
  | WebFetchInput
  | WebSearchInput
  | WorkflowInput;
```

### Agent

**Tool name:** `Agent`. The previous name `Task` is still accepted as an alias when this tool is available to the session.

The `tools` array in the [`SDKSystemMessage`](#sdksystemmessage) init message lists this tool as `Task` for backward compatibility.

> [!NOTE]
>
> The `mode` field is deprecated and ignored on Claude Code v2.1.212 or later. A subagent runs in either the parent session's permission mode or its definition's [`permissionMode`](#agentdefinition), and the [subagent inheritance rules](/docs/en/agent-sdk/permissions#available-modes) decide which.

```typescript theme={null}
type AgentInput = {
  description: string;
  prompt: string;
  subagent_type?: string;
  model?: "sonnet" | "opus" | "haiku" | "fable";
  effort?: "low" | "medium" | "high" | "xhigh" | "max";
  run_in_background?: boolean;
  name?: string;
  team_name?: string; // Deprecated; ignored
  mode?: "acceptEdits" | "auto" | "bypassPermissions" | "default" | "dontAsk" | "plan"; // Deprecated; ignored. The subagent inheritance rules decide a subagent's permission mode
  isolation?: "worktree" | "remote";
};
```

Launches a new agent to handle complex, multi-step tasks autonomously.

### AskUserQuestion

**Tool name:** `AskUserQuestion`

```typescript theme={null}
type AskUserQuestionInput = {
  questions: Array<{
    question: string;
    header: string;
    options: Array<{ label: string; description: string; preview?: string }>;
    multiSelect: boolean;
  }>;
  answers?: Record<string, string>;
  annotations?: Record<string, { preview?: string; notes?: string }>;
  metadata?: { source?: string };
};
```

Asks the user clarifying questions during execution. See [Handle approvals and user input](/docs/en/agent-sdk/user-input#handle-clarifying-questions) for usage details.

When a user skips a question, describe the skip in the `answers` field. To tell a skip from an answer in the [`tool_use_result`](#sdkusermessage) field, also set the [`unanswered`](#askuserquestion-2) field on the skipped question's entry in `updatedInput.annotations`. Set `unanswered` only when [`SDKSystemMessage.capabilities`](#sdksystemmessage) lists `ask_user_question_unanswered_v1`.

This `canUseTool` return value sets `answers` and `unanswered`:

```typescript theme={null}
return {
  behavior: "allow",
  updatedInput: {
    questions: input.questions,
    answers: { "Which database should I use?": "The user skipped this question" },
    annotations: { "Which database should I use?": { unanswered: "skipped" } }
  }
};
```

### Bash

**Tool name:** `Bash`

```typescript theme={null}
type BashInput = {
  command: string;
  timeout?: number; // milliseconds. Foreground: capped at 600000 by default, higher values are clamped. With run_in_background (Claude Code v2.1.285 or later): the background time limit, 1800000 when omitted, capped at 7200000 unless raised
  description?: string;
  run_in_background?: boolean;
  dangerouslyDisableSandbox?: boolean;
};
```

Executes Bash commands with optional timeout and background execution. The working directory persists between commands, including commands run in later turns of a multi-turn session; shell state such as exported environment variables doesn't. For the limits on which directory changes carry over, see [What persists between commands](/docs/en/tools-reference#what-persists-between-commands). For what sets the foreground ceiling, see [Timeout and output limits](/docs/en/tools-reference#timeout-and-output-limits). For the background time limit, see [Time limit for background commands](/docs/en/tools-reference#time-limit-for-background-commands).

### Monitor

**Tool name:** `Monitor`

```typescript theme={null}
type MonitorInput = {
  description: string;
  timeout_ms: number;
  command?: string;
  ws?: {
    url: string;
    protocols?: string[];
  };
};
```

Runs a background source and delivers each event to Claude so it can react without polling: `command` runs a script and emits one event per stdout line, and `ws` opens a WebSocket and emits one event per text frame. Provide exactly one of `command` or `ws`. The `ws` source requires Claude Code v2.1.195 or later.

`timeout_ms` is the watch's deadline in milliseconds:

* **Default and limits**: it defaults to 300000 and accepts values up to 3600000. The effective deadline is at most 1800000, which is 30 minutes, so a larger accepted value is shortened to that
* **At the deadline**: the watch ends and Claude receives one notice so it can start a new watch if it still needs one
* **Required in the type**: the exported type marks `timeout_ms` as required because the schema fills in the default; a call that omits it validates

When Monitor runs a command, it follows the same permission rules as Bash. See the [Monitor tool reference](/docs/en/tools-reference#monitor-tool) for WebSocket permissions, behavior, and provider availability.

### TaskOutput

Removed in Claude Code v2.1.277, together with its `TaskOutputInput` type. Previously retrieved output from a running or completed background task; Claude reads a background task's output file with `Read` instead.

A `disallowedTools` entry or a deny rule that still names `TaskOutput` is ignored without a warning.

### Edit

**Tool name:** `Edit`

```typescript theme={null}
type FileEditInput = {
  file_path: string;
  old_string: string;
  new_string: string;
  replace_all?: boolean;
};
```

Performs exact string replacements in files.

### Read

**Tool name:** `Read`

```typescript theme={null}
type FileReadInput = {
  file_path: string;
  offset?: number;
  limit?: number;
  pages?: string;
  allow_large?: boolean;
};
```

Reads files from the local filesystem, including text, images, PDFs, and Jupyter notebooks.

* Use `pages` for PDF page ranges (for example, `"1-5"`).
* `allow_large` lets Claude read a text file past the [usual size limits](/docs/en/tools-reference#large-files) when the session's context window has room. It requires Agent SDK v0.3.296 or later, which bundles Claude Code v2.1.296.

For a PDF, Claude receives the file's contents inside the Read call's `tool_result` content. A read that returns the `pdf` [output](#tool-output-types) carries a summary `text` block followed by a `document` block. One that returns the `parts` output carries the summary `text` block followed by one block per extracted page: an `image` block, or a `text` block naming the page when Claude Code couldn't render it as an image. Before Agent SDK v0.3.242, Claude Code delivered the file's contents as a separate `user` message after the tool result.

### Write

**Tool name:** `Write`

```typescript theme={null}
type FileWriteInput = {
  file_path: string;
  content: string;
};
```

Writes a file to the local filesystem, overwriting if it exists.

### Glob

**Tool name:** `Glob`

```typescript theme={null}
type GlobInput = {
  pattern: string;
  path?: string;
};
```

Fast file pattern matching that works with any codebase size.

### Grep

**Tool name:** `Grep`

```typescript theme={null}
type GrepInput = {
  pattern: string;
  path?: string;
  glob?: string;
  type?: string;
  output_mode?: "content" | "files_with_matches" | "count";
  "-i"?: boolean;
  "-o"?: boolean; // print only the matched parts of each line; requires output_mode: "content"
  "-n"?: boolean;
  "-B"?: number;
  "-A"?: number;
  "-C"?: number;
  context?: number;
  head_limit?: number;
  offset?: number;
  multiline?: boolean;
};
```

Search tool built on ripgrep with regex support.

### TaskStop

**Tool name:** `TaskStop`

```typescript theme={null}
type TaskStopInput = {
  task_id?: string;
  shell_id?: string; // Deprecated: use task_id
};
```

Stops a running background task or shell by ID. As of v2.1.198, `task_id` also accepts an agent-team teammate or a named background agent by agent ID or name.

### NotebookEdit

**Tool name:** `NotebookEdit`

```typescript theme={null}
type NotebookEditInput = {
  notebook_path: string;
  cell_id?: string;
  new_source: string;
  cell_type?: "code" | "markdown";
  edit_mode?: "replace" | "insert" | "delete";
};
```

Edits cells in Jupyter notebook files.

### WebFetch

**Tool name:** `WebFetch`

```typescript theme={null}
type WebFetchInput = {
  url: string;
  prompt: string;
  offset?: number;
};
```

Fetches content from a URL and processes it with an AI model.

`offset` is the number of characters to skip from the start of the page. Claude sets it to keep reading a long page. The field requires Agent SDK v0.3.290 or later.

### WebSearch

**Tool name:** `WebSearch`

```typescript theme={null}
type WebSearchInput = {
  query: string;
  allowed_domains?: string[];
  blocked_domains?: string[];
};
```

Searches the web and returns formatted results.

### Workflow

**Tool name:** `Workflow`

```typescript theme={null}
type WorkflowInput = {
  script?: string;
  name?: string;
  scriptPath?: string;
  args?: unknown; // any JSON value; the published typings render this as an object map
  resumeFromRunId?: string;
  title?: string; // ignored; the script's meta block sets the title
  description?: string; // ignored; the script's meta block sets the description
};
```

Runs a [dynamic workflow](/docs/en/workflows): a script that orchestrates many subagents in the background and returns one consolidated result. The `Workflow` tool is available in Agent SDK v0.3.149 and later. At least one of `script`, `name`, or `scriptPath` is required.

| Field | Type | Description |
| - | - | - |
| `script` | `string` | Inline workflow script. Must begin with `export const meta = { name, description }` as a literal, followed by the script body using `agent()`, `parallel()`, `pipeline()`, and `phase()`. An optional `phases` array in `meta` groups agents under named stages in the progress view |
| `name` | `string` | Name of a built-in workflow or one saved in `.claude/workflows/`. Resolved to a script |
| `scriptPath` | `string` | Path to a workflow script file on disk, such as the `scriptPath` a previous run returned. Takes precedence over `script` and `name`. Claude Code rejects `scriptPath` with an error when the session's tools don't include `Read` |
| `args` | `unknown` | Input value exposed to the script as the global `args`, for parameterized named workflows such as a research question or a list of file paths. Pass arrays and objects as actual JSON values, not as a JSON-encoded string |
| `resumeFromRunId` | `string` | Run ID of a prior `Workflow` invocation to resume. Completed `agent()` calls with unchanged inputs usually return cached results; the rest run live. [Resume after a pause](/docs/en/workflows#resume-after-a-pause) covers which completed calls re-run. Same session only |
| `title` | `string` | Ignored; the script's `meta` block sets the title |
| `description` | `string` | Ignored; the script's `meta` block sets the description |

### TodoWrite

**Tool name:** `TodoWrite`

```typescript theme={null}
type TodoWriteInput = {
  todos: Array<{
    content: string;
    status: "pending" | "in_progress" | "completed";
    activeForm: string;
  }>;
};
```

Creates and manages a structured task list for tracking progress.

> [!NOTE]
>
> The following tools are available by default only on Claude Opus 4.7, Claude Sonnet 4.6, Claude Haiku 4.5, and earlier models. On every other model, including model IDs Claude Code doesn't recognize, they aren't available unless you opt in:
>
> * `TodoWrite`
> * `TaskCreate`
> * `TaskGet`
> * `TaskUpdate`
> * `TaskList`
>
> Wherever the tools are available, Claude Code provides the four Task tools, or `TodoWrite` instead when you set `CLAUDE_CODE_ENABLE_TASKS=0`.
>
> &#xA;This default set applies in Claude Code v2.1.268 and later, which the TypeScript Agent SDK bundles from v0.3.268.
>
> See [Model availability](/docs/en/agent-sdk/todo-tracking#model-availability) to opt in.

### TaskCreate

**Tool name:** `TaskCreate`

```typescript theme={null}
type TaskCreateInput = {
  subject: string;
  description: string;
  activeForm?: string;
  metadata?: Record<string, unknown>;
};
```

Creates a single task and returns its assigned ID.

### TaskUpdate

**Tool name:** `TaskUpdate`

```typescript theme={null}
type TaskUpdateInput = {
  taskId: string;
  status?: "pending" | "in_progress" | "completed" | "deleted";
  subject?: string;
  description?: string;
  activeForm?: string;
  addBlocks?: string[];
  addBlockedBy?: string[];
  owner?: string;
  metadata?: Record<string, unknown>;
};
```

Patches one task by ID. Set `status` to `"deleted"` to remove it.

### TaskGet

**Tool name:** `TaskGet`

```typescript theme={null}
type TaskGetInput = {
  taskId: string;
};
```

Returns full details for one task, or `null` when the ID is not found.

### TaskList

**Tool name:** `TaskList`

```typescript theme={null}
type TaskListInput = {};
```

Returns a snapshot of all tasks in the current list.

### ExitPlanMode

**Tool name:** `ExitPlanMode`

```typescript theme={null}
type ExitPlanModeInput = {
  /** Deprecated: no longer used. */
  allowedPrompts?: Array<{
    tool: "Bash";
    prompt: string;
  }>;
  [k: string]: unknown;
};
```

Exits plan mode. The `allowedPrompts` field is deprecated and ignored; Claude Code still accepts it so existing callers and transcripts validate. Before v2.1.205, it requested prompt-based Bash permissions for implementing the plan.

### ListMcpResources

**Tool name:** `ListMcpResourcesTool`

```typescript theme={null}
type ListMcpResourcesInput = {
  server?: string;
};
```

Lists available MCP resources from connected servers.

### ReadMcpResource

**Tool name:** `ReadMcpResourceTool`

```typescript theme={null}
type ReadMcpResourceInput = {
  server: string;
  uri: string;
};
```

Reads a specific MCP resource from a server.

### EnterWorktree

**Tool name:** `EnterWorktree`

```typescript theme={null}
type EnterWorktreeInput = {
  name?: string;
  path?: string;
};
```

Creates and enters a temporary git worktree for isolated work. Pass `path` to switch into an existing worktree instead of creating a new one. On first entry the target must be a registered worktree of the current repository or, in a multi-repo workspace, of a repository nested inside it; from within a worktree session it must be under `.claude/worktrees/` of the session's repository. `name` and `path` are mutually exclusive.

### ExitWorktree

**Tool name:** `ExitWorktree`

```typescript theme={null}
type ExitWorktreeInput = {
  action: "keep" | "remove";
  discard_changes?: boolean;
};
```

Exits the current git worktree and returns to the original working directory. The `keep` action leaves the worktree and branch on disk, while `remove` deletes both. `discard_changes` must be `true` when removing a worktree that has uncommitted files or unmerged commits.

### EnterPlanMode

**Tool name:** `EnterPlanMode`

```typescript theme={null}
type EnterPlanModeInput = {};
```

Enters plan mode, where Claude researches and presents a plan before making changes.

### CronCreate

**Tool name:** `CronCreate`

```typescript theme={null}
type CronCreateInput = {
  cron: string;
  prompt: string;
  recurring?: boolean;
  durable?: boolean;
};
```

Schedules a prompt to run on a 5-field cron schedule in local time. Set `recurring` to `false` to fire once at the next match. Jobs are session-scoped by default. See [Session-scoped scheduled tasks](/docs/en/scheduled-tasks).

Setting `durable` to `true` requests persistence to `.claude/scheduled_tasks.json` so the job survives restarts. Durable scheduling isn't available in every session: when it isn't, Claude Code accepts `durable: true` but creates the job session-only. Read the output's `durable` field to see whether the job persisted.

### CronDelete

**Tool name:** `CronDelete`

```typescript theme={null}
type CronDeleteInput = {
  id: string;
};
```

Deletes a scheduled cron job by the ID returned from `CronCreate`.

### CronList

**Tool name:** `CronList`

```typescript theme={null}
type CronListInput = {};
```

Lists the scheduled cron jobs: durable jobs from `.claude/scheduled_tasks.json` and session-only jobs from the current session.

### ScheduleWakeup

**Tool name:** `ScheduleWakeup`

```typescript theme={null}
type ScheduleWakeupInput = {
  delaySeconds?: number; // required unless stop is true
  reason?: string; // required unless stop is true
  prompt?: string; // required unless stop is true
  noop?: boolean;
  stop?: boolean;
};
```

Schedules a one-shot wake-up that fires the given prompt after a delay. This tool backs the self-paced `/loop` command. The runtime clamps `delaySeconds` to between 60 and 3600 seconds.

The Boolean fields do the following when `true`:

* `noop`: reports a wake-up where nothing changed.
* `stop`: cancels the pending wakeup and ends any self-paced `/loop`. Requires Claude Code v2.1.202 or later.

See the [ScheduleWakeup row in the tools reference](/docs/en/tools-reference).

### RemoteTrigger

**Tool name:** `RemoteTrigger`

```typescript theme={null}
type RemoteTriggerInput = {
  action:
    | "list"
    | "get"
    | "create"
    | "update"
    | "run"
    | "create_webhook_trigger"
    | "list_runs"
    | "get_run_log";
  trigger_id?: string;
  session_id?: string;
  cursor?: string;
  body?: {
    [k: string]: unknown;
  };
};
```

Manages [cloud scheduled tasks](/docs/en/routines), formerly routines: the scheduled and triggered Claude Code runs hosted in the cloud. This tool backs the `/schedule` command. `trigger_id` is required for the `get`, `update`, `run`, and `list_runs` actions. `body` is required for `create`, `update`, and `create_webhook_trigger`, and optional for `run`.

`create_webhook_trigger`, `list_runs`, and `get_run_log` each require a minimum Claude Code version:

* **`create_webhook_trigger`**: attaches an event source to an existing scheduled task, such as a [GitHub event](/docs/en/routines#add-a-github-trigger) that fires it. The `body` names the source, the events, and the task to fire. Requires Claude Code v2.1.225 or later.
* **`list_runs` and `get_run_log`**: `list_runs` lists a scheduled task's recent runs, and `get_run_log` reads one run's log. `session_id` names the run to read, from a `list_runs` result, and `cursor` pages through either action's results. Both actions require Claude Code v2.1.227 or later.

This tool is available only when the session is authenticated with a claude.ai account on a plan with cloud scheduled tasks enabled. It is absent when your organization's `allow_remote_sessions` policy is off. On Claude Code v2.1.227 or later, the tool is also absent when an Owner has [turned off scheduled tasks for the organization](/docs/en/routines#routines-are-disabled-by-your-organizations-policy).

### PushNotification

**Tool name:** `PushNotification`

```typescript theme={null}
type PushNotificationInput = {
  message: string;
  status?: "proactive";
};
```

Sends a proactive push notification to the user. Keep `message` under 200 characters because mobile operating systems truncate longer text. See the [PushNotification row in the tools reference](/docs/en/tools-reference) for provider availability; push delivery runs through Anthropic-hosted infrastructure that isn't accessible from Amazon Bedrock, Claude Platform on AWS, Google Cloud's Agent Platform, or Microsoft Foundry.

### REPL

Runs the JavaScript that Claude writes in [Code Mode](/docs/en/code-mode). Through Claude Code v2.1.274, `CLAUDE_CODE_REPL=1` in the [`env` option](#options) turned on an earlier experimental tool with this name.

### ReportFindings

**Tool name:** `ReportFindings`

```typescript theme={null}
type ReportFindingsInput = {
  level?: "low" | "medium" | "high" | "xhigh" | "max";
  findings: Array<{
    file: string;
    line?: number;
    summary: string;
    failure_scenario: string;
    short_summary?: string;
    category?: string;
    severity?: "important" | "pre_existing" | "nit";
    verdict?: "CONFIRMED" | "PLAUSIBLE";
    outcome?: "fixed" | "skipped" | "no_change_needed";
  }>;
};
```

Reports code-review findings as a structured list so Claude Code can render them instead of printing them as text. Findings are ordered most-severe first, with at most 32 per call, and the array is empty when none survived. Requires Claude Code v2.1.196 or later.

`level` is optional and holds the effort level Claude reports for the review. Claude Code doesn't compare it with the level the review ran at, so the two can differ.

Each finding carries these fields:

* `file`: repo-relative path the finding is in. The optional `line` is the 1-indexed line it anchors to.
* `summary`: statement of the defect. `failure_scenario` describes the concrete inputs and state that lead to the wrong output or crash.
* `short_summary`: optional compressed label of at most 60 characters for compact display. Requires Claude Code v2.1.212 or later.
* `category`: optional short kebab-case slug of the finding type, such as `correctness` or `test-coverage`. Requires Claude Code v2.1.199 or later.
* `severity`: optional rating of the finding. Requires Claude Code v2.1.328 or later.
* `verdict`: set when a verify pass ran; absent on inline-only reviews.
* `outcome`: set only when re-reporting after applying fixes.

### Artifact

**Tool name:** `Artifact`

```typescript theme={null}
type ArtifactInput = {
  action?: "publish" | "list";
  file_path?: string;
  favicon?: string;
  icon?: string;
  limit?: number;
  scope?: "mine" | "shared" | "all";
  title?: string;
  description?: string;
  label?: string;
  url?: string;
  force?: boolean;
  capabilities?: Record<string, unknown>;
  contract?: "latest" | string;
};
```

Publishes a local `.html` or `.md` file as a hosted artifact page, or lists the user's published artifacts. Omit `action` or pass `"publish"` to publish `file_path`, which is required for the publish action. Each field below applies to a publish:

* `icon`: one short generic word for the artifact's browser-tab icon, such as `chart` or `map`. Claude includes it on a first publish and omits it on an update, which keeps the artifact's stored icon.
* `favicon`: deprecated, and Claude omits it.
* `title`: names the published page in the browser tab and gallery when the HTML file has no `<title>` tag.
* `url`: targets an existing artifact to update in place instead of creating a new one.

`force` is a last-resort overwrite that discards a newer version another session published. On a conflict, the failed publish returns the newer content; Claude merges its changes onto that content, or re-reads the artifact, and publishes again. Pass `force` only when the user explicitly asks to discard that version.

Pass `"list"` to enumerate the user's published artifacts; only `limit` and `scope` may accompany it. `scope` defaults to `"mine"`, which lists artifacts the user owns; `"shared"` lists artifacts other people shared with the user, and `"all"` lists both.

`limit` sets the most artifacts a listing returns, from 1 to 200. A `limit` above 50 requires Agent SDK v0.3.292 or later. Without `limit`, a listing returns up to 25.

* `capabilities`: the runtime capabilities the published page uses, keyed by capability name, such as the [connectors the page may call](/docs/en/artifacts#pull-live-data-with-mcp-connectors). The artifact service validates the declaration and rejects a publish that names a capability the account can't use or gives one an invalid config. Pass `{}` to clear a stored declaration, and omit the field on a redeploy to keep it. Requires Agent SDK v0.3.235 or later.
* `contract`: the runtime version the published page runs against. Omit it to keep the artifact's current version, pass `"latest"` to upgrade, or pass a specific version to pin or roll back. Requires Agent SDK v0.3.235 or later.

The types are exported, but the tool is off by default in Agent SDK sessions. Publishing also requires every condition in the [artifacts availability table](/docs/en/artifacts#availability), which sessions authenticated with an API key don't meet.

### Projects

**Tool name:** `Projects`

```typescript theme={null}
type ProjectsInput = {
  method:
    | "project_info"
    | "project_read"
    | "project_search"
    | "project_write"
    | "project_delete";
  path?: string;
  content?: string;
  local_path?: string;
  present_to_user?: boolean;
  query?: string;
  n?: number;
};
```

Reads and writes the claude.ai Project attached to the session. Dispatches on `method`:

* `project_info`: returns project metadata and the doc list.
* `project_read`: reads one doc by `path`.
* `project_search`: queries the project's knowledge base with `query`. `n` caps the hits and defaults to `5`.
* `project_write`: creates or replaces a doc at `path` from exactly one of `content`, which carries inline text, or `local_path`, which names a file inside the working directory. `present_to_user: true` marks the written doc as the deliverable the user needs to see.
* `project_delete`: deletes a doc by `path`.

### ReadMcpResourceDir

**Tool name:** `ReadMcpResourceDirTool`

```typescript theme={null}
type ReadMcpResourceDirInput = {
  server: string;
  uri: string;
};
```

Lists the direct children of a directory resource on an MCP server. Only usable against a server that has declared support for directory listing; the listing isn't recursive. Directory listing isn't enabled in every session: when it's off, the call returns an empty `resources` list and the `error` field reports that directory listing isn't enabled.

### RefreshMcpTools

**Tool name:** `RefreshMcpTools`

```typescript theme={null}
type RefreshMcpToolsInput = {
  server?: string; // refresh only this server; omit to refresh all connected servers
};
```

Re-queries the tool list of connected MCP servers and applies any changes. The types are exported, but Claude Code registers the tool only when you set `CLAUDE_CODE_ENABLE_REFRESH_MCP_TOOLS=1` in the [`env` option](#options), and only in sessions with at least one MCP server. Requires Claude Code v2.1.211 or later.

### ShowOnboardingRolePicker

**Tool name:** `ShowOnboardingRolePicker`

```typescript theme={null}
type ShowOnboardingRolePickerInput = {};
```

Renders a clickable role-picker chip row during Cowork onboarding so the user can pick their role and get a matching plugin installed. Takes no arguments; the role list is defined by the client. The call blocks until the user responds.

### McpInput

**Tool name:** dynamic MCP tool names of the form `mcp__<server>__<tool>`

```typescript theme={null}
type McpInput = {
  [k: string]: unknown;
};
```

MCP tool arguments are an open object: each server defines its own parameters, so the type places no constraints on field names or values. Consult the server's own tool schema for the fields a specific tool accepts.

## Tool Output Types

Documentation of output schemas for built-in Claude Code tools. These types are exported from `@anthropic-ai/claude-agent-sdk/sdk-tools` and represent the actual response data returned by each tool.

### `ToolOutputSchemas`

Union of tool output types exported from `@anthropic-ai/claude-agent-sdk/sdk-tools`; members include:

```typescript theme={null}
type ToolOutputSchemas =
  | AgentOutput
  | ArtifactOutput
  | AskUserQuestionOutput
  | BashOutput
  | CronCreateOutput
  | CronDeleteOutput
  | CronListOutput
  | EnterPlanModeOutput
  | EnterWorktreeOutput
  | ExitPlanModeOutput
  | ExitWorktreeOutput
  | FileEditOutput
  | FileReadOutput
  | FileWriteOutput
  | GlobOutput
  | GrepOutput
  | ListMcpResourcesOutput
  | McpOutput
  | MonitorOutput
  | NotebookEditOutput
  | ProjectsOutput
  | PushNotificationOutput
  | ReadMcpResourceDirOutput
  | ReadMcpResourceOutput
  | RefreshMcpToolsOutput
  | RemoteTriggerOutput
  | ReportFindingsOutput
  | ScheduleWakeupOutput
  | ShowOnboardingRolePickerOutput
  | TaskCreateOutput
  | TaskGetOutput
  | TaskListOutput
  | TaskStopOutput
  | TaskUpdateOutput
  | TodoWriteOutput
  | WebFetchOutput
  | WebSearchOutput
  | WorkflowOutput;
```

### Agent

**Tool name:** `Agent`. The previous name `Task` is still accepted as an alias when this tool is available to the session.

```typescript theme={null}
type AgentOutput =
  | {
      status: "completed";
      agentId: string;
      agentType?: string;
      content: Array<{ type: "text"; text: string; citations?: unknown[] | null }>;
      resolvedModel?: string;
      modelsUsed?: string[];
      totalToolUseCount: number;
      totalDurationMs: number;
      totalTokens: number;
      usage: {
        input_tokens: number;
        output_tokens: number;
        cache_creation_input_tokens: number | null;
        cache_read_input_tokens: number | null;
        server_tool_use: {
          web_search_requests: number;
          web_fetch_requests: number;
        } | null;
        service_tier: string | null;
        cache_creation: {
          ephemeral_1h_input_tokens: number;
          ephemeral_5m_input_tokens: number;
        } | null;
        inference_geo?: string | null;
        speed?: string | null;
        iterations?: unknown;
        output_tokens_details?: {
          thinking_tokens?: number | null;
        } | null;
        fallback_credit?: unknown;
      };
      toolsUsed?: string[];
      toolStats?: {
        readCount: number;
        searchCount: number;
        bashCount: number;
        editFileCount: number;
        linesAdded: number;
        linesRemoved: number;
        otherToolCount: number;
        frameCount?: number;
      };
      prompt: string;
      worktreePath?: string;
      worktreeBranch?: string;
    }
  | {
      status: "async_launched";
      isAsync?: true;
      agentId: string;
      description: string;
      resolvedModel?: string;
      modelsUsed?: string[];
      prompt: string;
      outputFile: string;
      canReadOutputFile?: boolean;
    }
  | {
      status: "remote_launched";
      taskId: string;
      sessionUrl: string;
      description: string;
      prompt: string;
      outputFile: string;
    };
```

Returns the result from the subagent. Discriminated on the `status` field: `"completed"` for finished tasks, `"async_launched"` for background tasks, and `"remote_launched"` for tasks Claude Code dispatched to a cloud session, where `sessionUrl` links to that session and `taskId` identifies it.

On the `completed` variant, `resolvedModel` names the model the subagent started on, which can differ from the requested `model` input when [`availableModels`](/docs/en/model-config#restrict-model-selection) or another override applies. This field requires Claude Code v2.1.174 or later. On `async_launched`, it names the model in use when the task moved to the background.

`modelsUsed` lists the models the subagent used, in order. The field is present only when a mid-run swap happened, and a model appears again when the run swapped back to it. On `async_launched`, the list covers the models used before backgrounding. Both `modelsUsed` and the backgrounding behavior of `resolvedModel` require Claude Code v2.1.212 or later.

If Claude Code [kept the subagent's isolated worktree](/docs/en/worktrees#isolate-subagents-with-worktrees), `worktreePath` on the `completed` result is where to find it. `worktreeBranch` is its branch, present when Claude Code created the worktree with git.

Claude Code fills `usage` and `totalTokens` from the subagent's final API request, not from the whole run, so `usage.service_tier` is the service tier string the API reported on that request. When present, `usage.output_tokens_details.thinking_tokens` is the number of that request's output tokens that were thinking tokens. The `output_tokens_details` field requires TypeScript SDK v0.3.228 or later, which bundles Claude Code v2.1.228. The `fallback_credit` field requires TypeScript SDK v0.3.285 or later, which bundles Claude Code v2.1.285.

`usage.output_tokens_details` matches [`Usage.output_tokens_details`](#usage) in meaning, scoped to that final request, but every level of it is optional here. Guard both the object and the field, for example `usage.output_tokens_details?.thinking_tokens ?? 0`, rather than reading it directly.

Before v2.1.207, the published type was narrower. It omitted `worktreePath`, `worktreeBranch`, `citations`, `toolStats.frameCount`, and the `inference_geo`, `speed`, and `iterations` usage fields, and it typed `service_tier` as `"standard" | "priority" | "batch"`. Fields the type marks optional can be absent on results recorded by earlier versions.

### AskUserQuestion

**Tool name:** `AskUserQuestion`

```typescript theme={null}
type AskUserQuestionOutput = {
  questions: Array<{
    question: string;
    header: string;
    options: Array<{ label: string; description: string; preview?: string }>;
    multiSelect: boolean;
  }>;
  answers: Record<string, string>;
  response?: string;
  annotations?: Record<string, { preview?: string; notes?: string; unanswered?: "skipped" | "replied_in_chat" | "dismissed" }>;
  afkTimeoutMs?: number;
};
```

Returns the questions asked and the user's answers. `response` is set when the user typed a freeform reply instead of answering the structured questions; when present, Claude receives "The user responded: …" instead of the per-question answer list.

When your app sets `unanswered`, use `skipped` if the user skipped the question, `replied_in_chat` if they sent a chat message instead, or `dismissed` if they closed the question.

### Bash

**Tool name:** `Bash`

```typescript theme={null}
type BashOutput = {
  stdout: string;
  stderr: string;
  rawOutputPath?: string;
  interrupted: boolean;
  isImage?: boolean;
  backgroundTaskId?: string;
  backgroundedByUser?: boolean;
  timedOutAfterMs?: number;
  backgroundCwdHint?: string;
  backgroundEndsWithFinalResponse?: true;
  dangerouslyDisableSandbox?: boolean;
  returnCodeInterpretation?: string;
  noOutputExpected?: boolean;
  structuredContent?: unknown[];
  persistedOutputPath?: string;
  persistedOutputSize?: number;
  staleReadFileStateHint?: string;
  ghRateLimitHint?: string;
  gitOperation?: {
    commit?: { sha: string; kind: "committed" | "amended" | "cherry-picked"; branch?: string };
    push?: { branch: string };
    branch?: { ref: string; action: "merged" | "rebased" };
    pr?: {
      number: number;
      url?: string;
      action: "created" | "edited" | "merged" | "commented" | "closed" | "reopened" | "ready" | "draft" | "auto-merge-enabled" | "auto-merge-disabled";
    };
  };
};
```

The `stdout`, `stderr`, and `backgroundTaskId` fields carry:

| Field | What it carries |
| - | - |
| `stdout` | The command's stdout and stderr, merged into one interleaved stream |
| `stderr` | Notices the tool itself adds, such as a shell working-directory reset, not the command's stderr |
| `backgroundTaskId` | Present for background commands |

`timedOutAfterMs` is the timeout in milliseconds, set when the command reached its timeout and moved to the background rather than starting there explicitly. `backgroundCwdHint` is set when the backgrounded command contained a directory-change builtin such as `cd`, `pushd`, `popd`, or `chdir`, and notes that the session working directory didn't change. Both fields require Claude Code v2.1.210 or later.

When a subagent running in the foreground owns a backgrounded command, the command [ends when that subagent's run ends](/docs/en/tools-reference#when-a-background-command-stops). Claude Code sets `backgroundEndsWithFinalResponse` to `true` on such commands, and omits the field when the command survives the turn, as commands started by the main conversation or by background subagents do. The field requires Claude Code v2.1.227 or later.

Claude Code sets `gitOperation.commit.branch` to the branch named in git's commit summary line, and omits it for a commit made on a detached HEAD. The field requires Agent SDK v0.3.227 or later. Claude Code reports a `gh pr reopen` command as the `reopened` PR action, which requires Agent SDK v0.3.234 or later.

### Monitor

**Tool name:** `Monitor`

```typescript theme={null}
type MonitorOutput = {
  taskId: string;
  timeoutMs: number;
  persistent?: boolean;
  keptInSandboxByCheck?: boolean;
  /** True when the monitor stops at the calling subagent's final response. */
  endsWithFinalResponse?: true;
};
```

Returns the background task ID for the running monitor. Use this ID with `TaskStop` to cancel the watch early.

### Edit

**Tool name:** `Edit`

```typescript theme={null}
type FileEditOutput = {
  filePath: string;
  oldString: string;
  newString: string;
  originalFile: string | null;
  structuredPatch: Array<{
    oldStart: number;
    oldLines: number;
    newStart: number;
    newLines: number;
    lines: string[];
  }>;
  userModified: boolean;
  replaceAll: boolean;
  gitDiff?: {
    filename: string;
    status: "modified" | "added";
    additions: number;
    deletions: number;
    changes: number;
    patch: string;
    repository?: string | null;
  };
};
```

Returns the structured diff of the edit operation.

### Read

**Tool name:** `Read`

```typescript theme={null}
type FileReadOutput =
  | {
      type: "text";
      file: {
        filePath: string;
        content: string;
        numLines: number;
        startLine: number;
        totalLines: number;
        /** True when a whole-file read was auto-paginated because it exceeded the token cap (the content is a partial first page). */
        truncatedByTokenCap?: boolean;
        /** Why the Edit tool would refuse the file. */
        notText?: "utf16be" | "utf32le" | "not_utf8" | "nul" | "utf16le_odd_length";
      };
    }
  | {
      type: "image";
      file: {
        base64: string;
        type: "image/jpeg" | "image/png" | "image/gif" | "image/webp";
        originalSize: number;
        dimensions?: {
          originalWidth?: number;
          originalHeight?: number;
          displayWidth?: number;
          displayHeight?: number;
        };
      };
    }
  | {
      type: "notebook";
      file: {
        filePath: string;
        cells: unknown[];
        /** Set when cells holds only some of a notebook too large to read whole. */
        part?: { firstCell: number; totalCells: number };
      };
    }
  | {
      type: "pdf";
      file: {
        filePath: string;
        base64: string;
        originalSize: number;
      };
    }
  | {
      type: "parts";
      file: {
        filePath: string;
        originalSize: number;
        count: number;
        outputDir: string;
      };
      /** Document page number of the first extracted page; labels the page images in the tool_result content. */
      firstPage?: number;
      /** In-process only: the page-image bytes are delivered as image blocks in the tool_result content and aren't retained on the emitted tool_use_result, so this key is absent there. */
      pages?: {
        base64: string;
        mediaType: "image/jpeg" | "image/png" | "image/gif" | "image/webp";
        error?: string;
      }[];
    };
```

Returns file contents in a format appropriate to the file type. Discriminated on the `type` field.

Agent SDK v0.3.317 removes `"file_unchanged"` from `FileReadOutput`, so code that checks for it stops compiling. Match your fix to the [Claude Code version](#installation) that produced your Read results:

* **Only v2.1.317 or later**: delete the check.
* **An earlier version, saved results included**: declare the removed type and cast the Read call's [`tool_use_result`](#sdkusermessage).

For an earlier version, pass this function the user message that carries the Read result, then check the `type` of what it returns:

```typescript theme={null}
import type { SDKUserMessage } from "@anthropic-ai/claude-agent-sdk";
import type { FileReadOutput } from "@anthropic-ai/claude-agent-sdk/sdk-tools";

type FileUnchanged = {
  type: "file_unchanged";
  file: { filePath: string };
  source?: "seeded";
};

function readResult(message: SDKUserMessage) {
  return message.tool_use_result as FileReadOutput | FileUnchanged;
}
```

### Write

**Tool name:** `Write`

```typescript theme={null}
type FileWriteOutput = {
  type: "create" | "update";
  filePath: string;
  content: string;
  structuredPatch: Array<{
    oldStart: number;
    oldLines: number;
    newStart: number;
    newLines: number;
    lines: string[];
  }>;
  originalFile: string | null;
  gitDiff?: {
    filename: string;
    status: "modified" | "added";
    additions: number;
    deletions: number;
    changes: number;
    patch: string;
    repository?: string | null;
  };
  userModified?: boolean;
};
```

Returns the write result with structured diff information. What `originalFile` and `structuredPatch` hold depends on the write:

* For a newly created file, `originalFile` is null and `structuredPatch` is empty
* On an overwrite, `originalFile` carries the previous content, except when that content is larger than about 10 MB: Claude Code then skips the diff and returns `originalFile` null and `structuredPatch` empty
* `structuredPatch` is also empty when the write changed nothing or the diff timed out

### Glob

**Tool name:** `Glob`

```typescript theme={null}
type GlobOutput = {
  durationMs: number;
  numFiles: number;
  filenames: string[];
  truncated: boolean;
  stoppedByMessage?: boolean; // true when a message sent to Claude stopped the search, so results may be incomplete; requires Claude Code v2.1.354 or later
  totalMatches?: number;
  countIsComplete?: boolean;
};
```

Returns file paths matching the glob pattern, sorted by modification time.

`totalMatches` and `countIsComplete` require Claude Code v2.1.191 or later. `totalMatches` reports the number of matching files before truncation. When `countIsComplete` is false, `totalMatches` is a lower bound because the underlying search truncated its own output.

### Grep

**Tool name:** `Grep`

```typescript theme={null}
type GrepOutput = {
  mode?: "content" | "files_with_matches" | "count";
  numFiles: number;
  filenames: string[];
  content?: string;
  numLines?: number;
  numMatches?: number;
  totalFiles?: number;
  totalLines?: number;
  appliedLimit?: number;
  appliedOffset?: number;
  timedOut?: boolean;
  stoppedByMessage?: boolean;
};
```

Returns search results. The shape varies by `mode`: file list, content with matches, or the number of matching lines per file. When the `multiline` input is `true` and the pattern can match a line break, `count` mode counts matches. In `count` mode, `numFiles` and `numMatches` are totals over the full result set. Before v2.1.208, a `head_limit` or `offset` that truncated the listed entries also truncated those totals.

The output can also include these fields:

* `totalFiles`: the total number of results before pagination, in `files_with_matches` mode. Requires Claude Code v2.1.208 or later.
* `totalLines`: the total number of lines before pagination, in `content` mode. Requires Claude Code v2.1.210 or later.
* `timedOut`: when `true`, the search stopped early, so results may be incomplete. Requires Claude Code v2.1.317 or later.
* `stoppedByMessage`: `true` when a message sent to Claude stopped the search. Requires Claude Code v2.1.354 or later.

### TaskStop

**Tool name:** `TaskStop`

```typescript theme={null}
type TaskStopOutput = {
  message: string;
  task_id: string;
  task_type: string;
  command?: string;
};
```

Returns confirmation after stopping the background task.

### NotebookEdit

**Tool name:** `NotebookEdit`

```typescript theme={null}
type NotebookEditOutput = {
  new_source: string;
  old_source?: string;
  old_cell_type?: "code" | "markdown" | "raw";
  cell_id?: string;
  cell_type: "code" | "markdown";
  language: string;
  edit_mode: string;
  error?: string;
  notebook_path: string;
  original_file: string;
  updated_file: string;
};
```

Returns the result of the notebook edit with original and updated file contents.

### WebFetch

**Tool name:** `WebFetch`

```typescript theme={null}
type WebFetchOutput = {
  bytes: number;
  code: number;
  codeText: string;
  result: string;
  durationMs: number;
  url: string;
  artifactRead?: {
    slug: string;
    ver?: string;
    seeded?: false;
  };
};
```

Returns the fetched content with HTTP status and metadata.

`artifactRead` is Claude Code's own record of an artifact read, present only when Claude fetched an artifact the session can publish to. Claude Code reads it back when a session resumes so a later publish builds on the right version; your code doesn't need to act on it. `slug` names the artifact, `ver` is the version the read put on record and is absent when it recorded none, and `seeded: false` marks a read whose full source didn't reach Claude. The `seeded` field requires Agent SDK v0.3.239 or later.

### WebSearch

**Tool name:** `WebSearch`

```typescript theme={null}
type WebSearchOutput = {
  query: string;
  results: Array<
    | {
        tool_use_id: string;
        content: Array<{ title: string; url: string }>;
      }
    | string
  >;
  durationSeconds: number;
  searchCount?: number;
};
```

Returns search results from the web.

### Workflow

**Tool name:** `Workflow`

```typescript theme={null}
type WorkflowOutput = {
  status: "async_launched" | "remote_launched";
  taskId: string;
  taskType?: "local_workflow" | "remote_agent";
  workflowName?: string;
  runId?: string;
  summary?: string;
  transcriptDir?: string;
  scriptPath?: string;
  sessionUrl?: string; // set when the workflow launched as a cloud session
  warning?: string;
  error?: string;
};
```

Returns immediately after the tool accepts the invocation. The final result arrives later as a task completion. Check `error` before treating the run as started: a script that fails its syntax check returns `status: "async_launched"` with `error` set, and never runs.

| Field | Type | Description |
| - | - | - |
| `status` | `"async_launched" \| "remote_launched"` | The tool accepted the invocation. `"async_launched"` for in-process runs, `"remote_launched"` for runs dispatched to a cloud session instead of running in-process |
| `taskId` | `string` | Background task identifier for the run |
| `taskType` | `"local_workflow" \| "remote_agent"` | Task type of the registered background task, matching the `status` arm |
| `workflowName` | `string` | The `meta.name` from the workflow script |
| `runId` | `string` | Workflow run identifier to pass as `resumeFromRunId` on a later invocation. Absent for `remote_launched` runs, where the cloud session URL is the resume handle |
| `summary` | `string` | One-line description of what the workflow does |
| `transcriptDir` | `string` | Directory where subagent transcripts are written during execution |
| `scriptPath` | `string` | Path to the persisted workflow script for this run. Edit it and pass back as `scriptPath` to rerun without resending the script |
| `sessionUrl` | `string` | Cloud session URL, set when `status` is `"remote_launched"` |
| `warning` | `string` | Non-blocking heads-up, such as local git state diverging from the pushed branch a cloud session will clone |
| `error` | `string` | Set when the script fails its syntax check. When present, the run did not start despite the launched status |

### TodoWrite

**Tool name:** `TodoWrite`

```typescript theme={null}
type TodoWriteOutput = {
  oldTodos: Array<{
    content: string;
    status: "pending" | "in_progress" | "completed";
    activeForm: string;
  }>;
  newTodos: Array<{
    content: string;
    status: "pending" | "in_progress" | "completed";
    activeForm: string;
  }>;
};
```

Returns the previous and updated task lists.

> [!NOTE]
>
> The following tools are available by default only on Claude Opus 4.7, Claude Sonnet 4.6, Claude Haiku 4.5, and earlier models. On every other model, including model IDs Claude Code doesn't recognize, they aren't available unless you opt in:
>
> * `TodoWrite`
> * `TaskCreate`
> * `TaskGet`
> * `TaskUpdate`
> * `TaskList`
>
> Wherever the tools are available, Claude Code provides the four Task tools, or `TodoWrite` instead when you set `CLAUDE_CODE_ENABLE_TASKS=0`.
>
> &#xA;This default set applies in Claude Code v2.1.268 and later, which the TypeScript Agent SDK bundles from v0.3.268.
>
> See [Model availability](/docs/en/agent-sdk/todo-tracking#model-availability) to opt in.

### TaskCreate

**Tool name:** `TaskCreate`

```typescript theme={null}
type TaskCreateOutput = {
  task: {
    id: string;
    subject: string;
    description?: string;
  };
};
```

Returns the created task with its assigned ID and, on Claude Code v2.1.317 or later, the description Claude Code saved. To display a new task's description, read the `task.description` field, and fall back to the streamed [`tool_use` input](/docs/en/agent-sdk/todo-tracking#monitor-todo-changes) when the field is absent.

### TaskUpdate

**Tool name:** `TaskUpdate`

```typescript theme={null}
type TaskUpdateOutput = {
  success: boolean;
  taskId: string;
  updatedFields: string[];
  error?: string;
  statusChange?: {
    from: string;
    to: string;
  };
};
```

Returns the update result, including which fields changed.

### TaskGet

**Tool name:** `TaskGet`

```typescript theme={null}
type TaskGetOutput = {
  task: {
    id: string;
    subject: string;
    description: string;
    status: "pending" | "in_progress" | "completed";
    blocks: string[];
    blockedBy: string[];
  } | null;
};
```

Returns the full task record, or `null` when the ID is not found.

### TaskList

**Tool name:** `TaskList`

```typescript theme={null}
type TaskListOutput = {
  tasks: Array<{
    id: string;
    subject: string;
    status: "pending" | "in_progress" | "completed";
    owner?: string;
    blockedBy: string[];
  }>;
};
```

Returns a snapshot of all tasks in the current list.

### ExitPlanMode

**Tool name:** `ExitPlanMode`

```typescript theme={null}
type ExitPlanModeOutput = {
  plan: string | null;
  isAgent: boolean;
  filePath?: string;
  hasTaskTool?: boolean;
  planWasEdited?: boolean;
  awaitingLeaderApproval?: boolean;
  requestId?: string;
};
```

Returns the plan state after exiting plan mode.

### ListMcpResources

**Tool name:** `ListMcpResourcesTool`

```typescript theme={null}
type ListMcpResourcesOutput = Array<{
  uri: string;
  name: string;
  mimeType?: string;
  description?: string;
  server: string;
}>;
```

Returns an array of available MCP resources.

### ReadMcpResource

**Tool name:** `ReadMcpResourceTool`

```typescript theme={null}
type ReadMcpResourceOutput = {
  contents: Array<{
    uri: string;
    mimeType?: string;
    text?: string;
    blobSavedTo?: string;
  }>;
  error?: string;
};
```

Returns the contents of the requested MCP resource.

### EnterWorktree

**Tool name:** `EnterWorktree`

```typescript theme={null}
type EnterWorktreeOutput = {
  worktreePath: string;
  worktreeBranch?: string;
  message: string;
};
```

Returns information about the git worktree.

### ExitWorktree

**Tool name:** `ExitWorktree`

```typescript theme={null}
type ExitWorktreeOutput = {
  action: "keep" | "remove";
  originalCwd: string;
  worktreePath: string;
  worktreeBranch?: string;
  tmuxSessionName?: string;
  discardedFiles?: number;
  discardedCommits?: number;
  message: string;
};
```

Returns the action taken and details about the worktree that was exited.

### EnterPlanMode

**Tool name:** `EnterPlanMode`

```typescript theme={null}
type EnterPlanModeOutput = {
  message: string;
};
```

Returns a confirmation that plan mode was entered.

### CronCreate

**Tool name:** `CronCreate`

```typescript theme={null}
type CronCreateOutput = {
  id: string;
  humanSchedule: string;
  recurring: boolean;
  durable?: boolean; // true when persisted to .claude/scheduled_tasks.json; false when session-only
  nextFireAt?: number;
  maxAgeMs?: number; // age at which a recurring job ends; requires Claude Code v2.1.330 or later
  otherOneShots?: Array<{ id: string; humanSchedule: string; prompt: string }>; // when the new job is one-shot: up to 10 other session-only one-shot jobs that haven't fired
};
```

Returns the job ID, a human-readable schedule, and the next run time. `nextFireAt` gives it in epoch milliseconds, with [jitter](/docs/en/scheduled-tasks#jitter) already applied, so it's when the job is set to run. `nextFireAt` requires TypeScript Agent SDK v0.3.299 or later and Claude Code v2.1.299 or later.

### CronDelete

**Tool name:** `CronDelete`

```typescript theme={null}
type CronDeleteOutput = {
  id: string;
  endedLoopWakeup?: true; // present when the deleted job was a wakeup, such as one that ScheduleWakeup set; requires Claude Code v2.1.321 or later
};
```

Returns the ID of the deleted job.

### CronList

**Tool name:** `CronList`

```typescript theme={null}
type CronListOutput = {
  jobs: {
    id: string;
    cron: string;
    humanSchedule: string;
    prompt: string;
    recurring?: boolean;
    durable?: boolean;
    nextFireAt?: number;
  }[];
};
```

Returns the scheduled cron jobs: durable jobs from `.claude/scheduled_tasks.json` and session-only jobs from the current session. A session-only job carries `durable: false`; jobs read from disk omit the field.

`nextFireAt` is the job's next run time in epoch milliseconds, [jitter](/docs/en/scheduled-tasks#jitter) included. No value is earlier than the `CronList` call: a job whose time [passed without a run](/docs/en/scheduled-tasks#how-scheduled-tasks-run) carries the call's time. The field requires TypeScript Agent SDK v0.3.299 or later and Claude Code v2.1.299 or later.

### ScheduleWakeup

**Tool name:** `ScheduleWakeup`

```typescript theme={null}
type ScheduleWakeupOutput = {
  scheduledFor: number;
  clampedDelaySeconds: number;
  wasClamped: boolean;
  stopped?: boolean;
  outsideLoop?: boolean;
  cancelledWakeups?: number;
};
```

Returns the wakeup's scheduled time as an epoch millisecond timestamp, the delay used, and whether the requested delay was clamped.

The output can also include these fields:

* `stopped`: true when the call used `stop: true` to cancel pending wakeups instead of scheduling one. Requires Claude Code v2.1.202 or later.
* `outsideLoop`: when true, the call set or cancelled a wakeup that isn't part of a [`/loop`](/docs/en/scheduled-tasks#let-claude-choose-the-interval). Requires Claude Code v2.1.354 or later.
* `cancelledWakeups`: how many pending wakeups a `stop: true` call cancelled. A value of 0 means nothing was pending, and a recurring `/loop` cron isn't cancelled by `stop: true`. Requires Claude Code v2.1.206 or later.

### RemoteTrigger

**Tool name:** `RemoteTrigger`

```typescript theme={null}
type RemoteTriggerOutput = {
  status: number;
  json: string;
  summary?: string;
};
```

Returns the API response status and body for the trigger operation.

### PushNotification

**Tool name:** `PushNotification`

```typescript theme={null}
type PushNotificationOutput = {
  message: string;
  pushSent?: boolean;
  localSent?: boolean;
  disabledReason?: "config_off" | "user_present" | "no_transport";
  sentAt?: string;
};
```

Returns delivery details, including whether a push or local notification was sent and why delivery was skipped.

### ReportFindings

**Tool name:** `ReportFindings`

```typescript theme={null}
type ReportFindingsOutput = {
  count: number;
  level?: "low" | "medium" | "high" | "xhigh" | "max";
  findings: Array<{
    file: string;
    line?: number;
    summary: string;
    failure_scenario: string;
    short_summary?: string;
    category?: string;
    severity?: "important" | "pre_existing" | "nit";
    verdict?: "CONFIRMED" | "PLAUSIBLE";
    outcome?: "fixed" | "skipped" | "no_change_needed";
  }>;
};
```

Returns the number of findings reported, the `level` value Claude passed, and the findings echoed back for the result body. Requires Claude Code v2.1.196 or later.

### Artifact

**Tool name:** `Artifact`

```typescript theme={null}
type ArtifactOutput =
  | {
      url: string;
      path: string;
      title?: string;
      version?: string;
      capabilities?: unknown;
      stored?: {
        contract: string;
        capabilities?: Record<string, unknown>;
      };
      warnings?: string[];
      contract?: string;
      updated?: boolean;
      liveSubscription?: string;
    }
  | {
      artifacts: Array<{
        title: string;
        url: string;
        updatedAt?: string;
        lastViewedAt?: string;
        rel?: "mine" | "shared";
      }>;
      truncated?: boolean;
      total?: number;
      total_at_least?: true;
      scope?: "shared" | "all";
    };
```

Returns the published page's `url` and the local `path` that was published for the publish action, with `updated` set to true when the publish redeployed an existing artifact, and `warnings` carrying any publish-time advisories. The list action returns the `artifacts` rows instead, with `truncated` set when more artifacts exist than the requested limit. On listings whose scope isn't `"mine"`, each row carries `rel` marking whether the user owns the artifact or it was shared with them, and the output's `scope` records which non-default scope produced the listing; both are absent on default listings.

A list result also reports `total`, the number of artifacts that match the listed scope, including ones beyond `limit`. When `total_at_least` is set, that number is a lower bound and more artifacts may exist. Both fields require Agent SDK v0.3.292 or later.

### Projects

**Tool name:** `Projects`

```typescript theme={null}
type ProjectsOutput =
  | {
      method: "project_info";
      notice?: string;
      name: string;
      description: string;
      instructions: string;
      docs: Array<{ path: string; created_at: string | null }>;
      files?: Array<{
        path: string;
        file_kind: string;
        created_at: string | null;
      }>;
      sync_sources?: Array<{
        type: string | null;
        config: Record<string, unknown>;
      }>;
      knowledge: {
        knowledge_size: number;
        max_knowledge_size: number;
      };
    }
  | {
      method: "project_read";
      notice?: string;
      path: string;
      file_kind?: string;
      content?: string;
      local_file?: string;
      created_at: string | null;
    }
  | {
      method: "project_search";
      notice?: string;
      rag: boolean;
      hits?: Array<{ name?: string; doc_uuid?: string; text?: string }>;
      docs?: string[];
    }
  | {
      method: "project_write";
      notice?: string;
      path: string;
      doc_uuid: string;
      replaced: boolean;
      present_to_user?: boolean;
      local_path?: string;
    }
  | {
      method: "project_delete";
      notice?: string;
      path: string;
      deleted: boolean;
    };
```

Discriminated on the `method` field, mirroring the input. `project_read` returns small text docs inline in `content` and writes larger docs to a `local_file` path instead; `project_search` returns RAG `hits` with `rag: true` when the project's index is available and falls back to a `docs` path list otherwise.

### ReadMcpResourceDir

**Tool name:** `ReadMcpResourceDirTool`

```typescript theme={null}
type ReadMcpResourceDirOutput = {
  resources: Array<{
    uri: string;
    name: string;
    mimeType?: string;
  }>;
  leftOut?: number; // how many children a large listing omits; requires Claude Code v2.1.339 or later
  error?: string;
};
```

Returns the direct children of the directory resource. Subdirectories appear with mimeType `"inode/directory"`; `error` carries a human-readable message when the server couldn't list the directory.

### RefreshMcpTools

**Tool name:** `RefreshMcpTools`

```typescript theme={null}
type RefreshMcpToolsOutput = Array<{
  server: string;
  status: "refreshed" | "error" | "not_connected";
  toolCount?: number; // tools now available from this server
  added?: string[]; // tool names this refresh added
  removed?: string[]; // tool names this refresh removed
  error?: string; // why the refresh failed or the server was unavailable
}>;
```

Returns one entry per server: `refreshed` means the re-queried tool list was applied, `error` means the re-query failed and the previous tool set was kept, and `not_connected` means the server has no live connection to query.

### ShowOnboardingRolePicker

**Tool name:** `ShowOnboardingRolePicker`

```typescript theme={null}
type ShowOnboardingRolePickerOutput = {
  role?: string;
  dismissed?: boolean;
};
```

Returns the user's selection: `role` when they picked a role chip or typed one, and `dismissed: true` when they closed the picker. An empty object means the user approved the call without picking a role.

### McpOutput

**Tool name:** dynamic MCP tool names of the form `mcp__<server>__<tool>`

```typescript theme={null}
type McpOutput =
  | string
  | {
      type: string;
      [k: string]: unknown;
    }[]
  | {
      [k: string]: unknown;
    };
```

MCP tool results are returned as a string or an array of content blocks, depending on the server. The trailing plain-object branch in the exported type is a schema-generation artifact. For a result that also carries `structuredContent` or resource links, see [`tool_use_result`](#sdkusermessage), which holds this value in its `content` member. At runtime the value may also be `undefined`, although the exported type doesn't model this.

## Permission Types

### `PermissionUpdate`

Operations for updating permissions.

```typescript theme={null}
type PermissionUpdate =
  | {
      type: "addRules";
      rules: PermissionRuleValue[];
      behavior: PermissionBehavior;
      destination: PermissionUpdateDestination;
    }
  | {
      type: "replaceRules";
      rules: PermissionRuleValue[];
      behavior: PermissionBehavior;
      destination: PermissionUpdateDestination;
    }
  | {
      type: "removeRules";
      rules: PermissionRuleValue[];
      behavior: PermissionBehavior;
      destination: PermissionUpdateDestination;
    }
  | {
      type: "setMode";
      mode: PermissionMode;
      destination: PermissionUpdateDestination;
    }
  | {
      type: "addDirectories";
      directories: string[];
      destination: PermissionUpdateDestination;
    }
  | {
      type: "removeDirectories";
      directories: string[];
      destination: PermissionUpdateDestination;
    };
```

### `PermissionBehavior`

```typescript theme={null}
type PermissionBehavior = "allow" | "deny" | "ask";
```

### `PermissionUpdateDestination`

```typescript theme={null}
type PermissionUpdateDestination =
  | "userSettings" // Global user settings
  | "projectSettings" // Per-directory project settings
  | "localSettings" // Local project settings
  | "session" // Current session only
  | "cliArg"; // CLI argument
```

### `PermissionRuleValue`

```typescript theme={null}
type PermissionRuleValue = {
  toolName: string;
  ruleContent?: string;
};
```

## Other Types

### `ApiKeySource`

Where the API key for the session's requests came from, reported as `apiKeySource` on the [`SDKSystemMessage`](#sdksystemmessage) init message.

```typescript theme={null}
type ApiKeySource =
  | "ANTHROPIC_API_KEY"
  | "apiKeyHelper"
  | "/login managed key"
  | "none"
  | "user"
  | "project"
  | "org"
  | "temporary"
  | "oauth";
```

Claude Code reports one of four values:

| Value | Key in use |
| - | - |
| `ANTHROPIC_API_KEY` | The key in the `ANTHROPIC_API_KEY` environment variable |
| `apiKeyHelper` | The key returned by your [`apiKeyHelper`](/docs/en/settings-reference#apikeyhelper) command |
| `/login managed key` | The key Claude Code stored when you logged in with a [Claude Console account](/docs/en/authentication#claude-console-authentication) |
| `none` | No API key. The session authenticates another way, such as a claude.ai login, a bearer token, or a cloud provider |

Agent SDK v0.3.234 and later list these four values in the type. The type also keeps `user`, `project`, `org`, `temporary`, and `oauth` so older code still compiles, and Claude Code doesn't report them.

### `SdkBeta`

Available beta features that can be enabled via the `betas` option. See [Beta headers](https://platform.claude.com/docs/en/api/beta-headers) for more information.

```typescript theme={null}
type SdkBeta = "context-1m-2025-08-07";
```

To run a session with a [1M-token context window](/docs/en/model-config#extended-context), set the `model` option to one of the following:

* A model that has that window by default, such as `claude-opus-5-5`. Its sessions [compact near 400K tokens](/docs/en/model-config#compaction-near-400k-on-a-1m-model) by default
* The `[1m]` variant of a model that has one, such as `claude-opus-4-6[1m]`

### `SlashCommand`

Information about an available command.

```typescript theme={null}
type SlashCommand = {
  name: string;
  description: string;
  argumentHint: string;
  aliases?: string[];
  builtin?: boolean;
};
```

`builtin` is `true` on a row when the command is Claude Code's own and typing `/name` runs it. It's absent for a command defined by a user, project, plugin, or MCP server, and for a bundled command that one of those [replaces by name](/docs/en/skills#resolve-skills-that-share-a-name). Requires Agent SDK v0.3.277 or later.

### `ModelInfo`

Information about an available model.

```typescript theme={null}
type ModelInfo = {
  value: string;
  resolvedModel?: string;
  displayName: string;
  description: string;
  supportsEffort?: boolean;
  supportedEffortLevels?: ("low" | "medium" | "high" | "xhigh" | "max")[];
  supportsAdaptiveThinking?: boolean;
  supportsFastMode?: boolean;
  supportsAutoMode?: boolean;
};
```

| Field | Type | Description |
| :- | :- | :- |
| `value` | `string` | Model identifier to pass in API calls |
| `resolvedModel` | `string \| undefined` | The model ID that this entry's `value` resolves to, such as `claude-haiku-5-5` for the `haiku` alias entry. Requires Claude Code v2.1.197 or later. |
| `displayName` | `string` | Human-readable display name |
| `description` | `string` | Description of the model's capabilities |
| `supportsEffort` | `boolean \| undefined` | Whether this model supports effort levels |
| `supportedEffortLevels` | `("low" \| "medium" \| "high" \| "xhigh" \| "max")[] \| undefined` | Effort levels this model accepts |
| `supportsAdaptiveThinking` | `boolean \| undefined` | Whether this model supports adaptive thinking, where Claude decides when and how much to think |
| `supportsFastMode` | `boolean \| undefined` | Whether this model supports fast mode |
| `supportsAutoMode` | `boolean \| undefined` | Whether this model supports auto mode |

### `AgentInfo`

Information about an available subagent that can be invoked via the Agent tool.

```typescript theme={null}
type AgentInfo = {
  name: string;
  description: string;
  model?: string;
};
```

| Field | Type | Description |
| :- | :- | :- |
| `name` | `string` | Agent type identifier (for example, `"Explore"`, `"general-purpose"`) |
| `description` | `string` | Description of when to use this agent |
| `model` | `string \| undefined` | Model this agent uses: an alias or model ID, or `'inherit'` for the parent's model. When it's `undefined`, Claude Code picks the model in the [subagent model order](/docs/en/sub-agents#choose-a-model) |

### `McpServerProvenance`

The MCP server that serves an `mcp__*` tool, and where that server's definition came from. The [`PreToolUse`](#pretoolusehookinput), `PostToolUse`, `PostToolUseFailure`, `PermissionRequest`, and `PermissionDenied` hook inputs carry it as `mcp_server`, and the [`CanUseTool`](#canusetool) options carry it as `mcpServer`. Both omit it for tools that don't come from an MCP server.

```typescript theme={null}
type McpServerProvenance = {
  name: string;
  source: string;
  built_in?: true;
};
```

| Field | Type | Description |
| :- | :- | :- |
| `name` | `string` | The name the server is registered under, the same value [`mcpServerStatus()`](#query-object) reports for it |
| `source` | `string` | Where the server's definition came from: `sdk`, `plugin`, or a configuration scope |
| `built_in` | `true \| undefined` | On hook inputs, `true` means the Desktop app or the VS Code extension started the session and identifies the server as its own. Requires Agent SDK v0.3.337 or later |

`source` takes one of the following values. The set is open, so treat a value you don't recognize as a configured source, never as `sdk`:

* **`sdk`**: an in-process server your application registered. Only the SDK host application can register one, so a configured server never reports `sdk`, whatever its name.
* **`plugin`**: a server a [plugin](/docs/en/agent-sdk/plugins) provides. Its `name` is the scoped `plugin:<plugin-name>:<server-name>` form described under [plugin-provided MCP servers](/docs/en/mcp#plugin-provided-mcp-servers).
* **A configuration scope**: `user`, `project`, `local`, `dynamic`, `managed`, `enterprise`, `claudeai`, or `agent`. A `.mcp.json` server reports `project`, and [MCP installation scopes](/docs/en/mcp#mcp-installation-scopes) defines `local`, `project`, and `user`. Servers your application passes in the [`mcpServers` option](#options), other than in-process SDK servers, report `dynamic`.

Base trust decisions on `source`, not on `name` or the `mcp__<server>__` tool-name prefix. For any source other than `sdk`, `name` is untrusted text: escape it before display.

`McpServerProvenance` and the fields that carry it require Agent SDK v0.3.274 or later.

### `McpServerStatus`

Status of a connected MCP server.

```typescript theme={null}
type McpServerStatus = {
  name: string;
  status: "connected" | "failed" | "needs-auth" | "pending" | "disabled";
  serverInfo?: {
    name: string;
    version: string;
  };
  error?: string;
  config?: McpServerStatusConfig;
  scope?: string;
  source?: string;
  tools?: {
    name: string;
    description?: string;
    annotations?: {
      readOnly?: boolean;
      destructive?: boolean;
      openWorld?: boolean;
    };
    _meta?: Record<string, unknown>;
  }[];
};
```

Use `source` to decide how far to trust a server, and the `_meta` on each `tools` entry to find a UI resource the server attached to that tool:

* **`source`**: where the server's definition came from, with the same values as `source` on [`McpServerProvenance`](#mcpserverprovenance). Base trust decisions on `source` rather than on `name`, because only your own in-process server reports `sdk`, whatever name any other server is registered under. If you don't recognize a `source` value, treat that server as you treat any server whose `source` isn't `sdk`. Requires Agent SDK v0.3.274 or later
* **`_meta`**: the `ui` object and the `ui/resourceUri` string from the `_meta` the server declared for the tool. Claude Code withholds every other `_meta` key. `ui/resourceUri` is an older top-level spelling of `ui.resourceUri`. When the server attaches an [MCP Apps UI resource](/docs/en/mcp#reference-mcp-resources) to the tool, `ui.resourceUri` or `ui/resourceUri` holds the resource's `ui://` URI. Fetch that URI with [`readMcpResource()`](#query-object) and render the resource in your application. Requires Agent SDK v0.3.280 or later

Claude Code sends `_meta` only when the [`capabilities`](#sdksystemmessage) array of the `system` message with subtype `init` lists `mcp_tool_ui_meta_v1`. You don't turn `mcp_tool_ui_meta_v1` on yourself.

#### When a tool's `_meta.ui` holds only `visibility`

If your server declares `ui.resourceUri` for a tool but the `_meta.ui` your application receives holds only `visibility`, the `ui` object the server sent failed one of Claude Code's checks. Compare the `_meta` in your server's `tools/list` response against the checks for each key:

* **`ui`**: reaches your application unchanged, including any members other than `resourceUri` and `visibility`, if all three checks pass:

  * `resourceUri` is absent, or is a string that starts with `ui://`
  * `visibility` is absent, or lists only `"model"` and `"app"`
  * The whole object is at most 4,096 characters when serialized as JSON

  If any of the checks fails, your application receives at most a `ui` whose only member is a `visibility` array with the `"model"` and `"app"` entries the server listed.
* **`ui/resourceUri`**: reaches your application if it is a string that starts with `ui://` and is at most 4,096 characters. Otherwise Claude Code drops it

When Claude Code is left with no `ui` member and no `ui/resourceUri` string to send, the `tools` entry has no `_meta` at all.

### `McpServerStatusConfig`

The configuration of an MCP server as reported by `mcpServerStatus()`. This is the union of all MCP server transport types.

```typescript theme={null}
type McpServerStatusConfig =
  | McpStdioServerConfig
  | McpSSEServerConfig
  | McpHttpServerConfig
  | McpSdkServerConfig
  | McpClaudeAIProxyServerConfig;
```

See [`McpServerConfig`](#mcpserverconfig) for details on each transport type.

### `AccountInfo`

Account information for the authenticated user.

```typescript theme={null}
type AccountInfo = {
  email?: string;
  organization?: string;
  subscriptionType?: string;
  tokenSource?: string;
  apiKeySource?: string;
  apiProvider?: string; // API backend, such as "firstParty" or "bedrock"
};
```

### `ModelUsage`

Per-model usage statistics returned in result messages. The `costUSD` value is a client-side estimate. See [Track cost and usage](/docs/en/agent-sdk/cost-tracking) for billing caveats.

```typescript theme={null}
type ModelUsage = {
  inputTokens: number;
  outputTokens: number;
  thinkingTokens?: number;
  cacheReadInputTokens: number;
  cacheCreationInputTokens: number;
  cacheCreationEphemeral5mInputTokens?: number;
  cacheCreationEphemeral1hInputTokens?: number;
  webSearchRequests: number;
  costUSD: number;
  contextWindow: number;
  maxOutputTokens: number;
  canonicalModel?: string;
  provider?: string;
  costBasis?: 'list' | 'managed' | 'unknown';
};
```

`thinkingTokens` counts the thinking tokens this model generated. `outputTokens` already includes them, so don't add the two together. The field is absent until a turn runs on a Claude Code version that records it, so a resumed session that began on an earlier version reports a partial count. `thinkingTokens` requires Agent SDK v0.3.257 or later.

The `canonicalModel` and `provider` fields require Claude Code v2.1.218 or later. `canonicalModel` is the canonical model ID that the pricing lookup uses; it can differ from the raw model string that keys the entry, for example when that string is a provider-specific ID or an alias.

`provider` names the API backend that served the model, such as `firstParty`, `bedrock`, `vertex`, `foundry`, `anthropicAws`, `mantle`, or `gateway`.

`costBasis` names the price table that priced the model's latest request: `list` for list price, `managed` for a [`modelPricing`](/docs/en/settings-reference#modelpricing) table, or `unknown` when neither matched the model ID. The field requires Claude Code v2.1.246 or later.

#### Cache-write token fields

`cacheCreationEphemeral5mInputTokens` and `cacheCreationEphemeral1hInputTokens` count cache-write tokens with 5-minute and 1-hour lifetimes. For the cache-write total, use `cacheCreationInputTokens`, which already includes the 5-minute and 1-hour counts and can exceed their sum. The 5-minute and 1-hour fields require Agent SDK v0.3.311 or later.

### `ConfigScope`

```typescript theme={null}
type ConfigScope = "local" | "user" | "project";
```

### `NonNullableUsage`

A version of [`Usage`](#usage) with every nullable field made non-nullable except `fallback_credit`, which can still be `null`.

```typescript theme={null}
type NonNullableUsage = {
  [K in keyof Usage]: K extends "fallback_credit"
    ? Usage[K]
    : NonNullable<Usage[K]>;
};
```

### `Usage`

Token usage statistics. This is the `BetaUsage` type from `@anthropic-ai/sdk`.

```typescript theme={null}
type Usage = {
  input_tokens: number;
  output_tokens: number;
  cache_creation_input_tokens: number | null;
  cache_read_input_tokens: number | null;
  cache_creation: {
    ephemeral_5m_input_tokens: number;
    ephemeral_1h_input_tokens: number;
  } | null;
  server_tool_use: BetaServerToolUsage | null;
  service_tier: "standard" | "priority" | "batch" | null;
  speed: "standard" | "fast" | null;
  inference_geo: string | null;
  iterations: BetaIterationsUsage | null;
  output_tokens_details: BetaOutputTokensDetails | null;
  fallback_credit: BetaFallbackCreditUsage | null;
};
```

`BetaServerToolUsage`, `BetaIterationsUsage`, `BetaOutputTokensDetails`, and `BetaFallbackCreditUsage` are defined in `@anthropic-ai/sdk`.

`output_tokens_details` breaks the billed output down by category. It currently carries one field, `thinking_tokens: number`, counting the output tokens the model generated as internal reasoning, including the thinking-block delimiters. The `output_tokens_details` field requires TypeScript SDK v0.3.228 or later, which bundles Claude Code v2.1.228.

* **Billing**: read the breakdown for observability, not for billing. `output_tokens` stays the authoritative total, and `output_tokens - thinking_tokens` approximates the non-reasoning output.
* **What the count covers**: the raw reasoning the model produced, which can be longer than the thinking text returned in the response body. The API computes it by re-tokenizing that raw text, so it can differ from the model's exact generation count by a few tokens.
* **Streaming**: on streamed assistant messages this breakdown, like `output_tokens`, is a `message_start` placeholder and carries no real count, so read it from the result message's `usage` as [Read output tokens from the result message](/docs/en/agent-sdk/cost-tracking#read-output-tokens-from-the-result-message) describes. On the result message, `thinking_tokens` reads `0` when the model or provider reports no breakdown.
* **`null` cases**: `output_tokens_details` itself is `null` on assistant messages Claude Code synthesizes, such as API-error messages.

Whether `Usage` carries `fallback_credit` depends on your installed `@anthropic-ai/sdk`, which added it in 0.115.0.

### `CallToolResult`

MCP tool result type (from `@modelcontextprotocol/sdk/types.js`). `structuredContent` is a JSON object that can be returned alongside `content`, including image blocks. See [Return structured data](/docs/en/agent-sdk/custom-tools#return-structured-data).

```typescript theme={null}
type CallToolResult = {
  content: Array<{
    type: "text" | "image" | "audio" | "resource" | "resource_link";
    // Additional fields vary by type
  }>;
  structuredContent?: Record<string, unknown>;
  isError?: boolean;
};
```

### `SDKMcpResourceLink`

One file an MCP tool returned by reference. Claude Code builds each entry from a `resource_link` block in the tool's result and delivers the list as `resourceLinks` on [`SDKUserMessage.tool_use_result`](#sdkusermessage), or as `resource_links` on [`SDKTaskNotificationMessage`](#sdktasknotificationmessage) when the call finished in the background. Requires Agent SDK v0.3.257 or later.

```typescript theme={null}
type SDKMcpResourceLink = {
  uri: string;
  name: string;
  title?: string;
  description?: string;
  mimeType?: string;
  size?: number;
  annotations?: Record<string, unknown>;
};
```

Claude Code drops a block whose `uri` or `name` isn't a string, and leaves out an optional field whose value isn't of the listed type.

| Field | Type | Description |
| :- | :- | :- |
| `uri` | `string` | URI of the resource, as the server returned it |
| `name` | `string` | Name the server gave the resource |
| `title` | `string \| undefined` | Display title, when the server set one |
| `description` | `string \| undefined` | Description, when the server set one |
| `mimeType` | `string \| undefined` | MIME type, when the server set one |
| `size` | `number \| undefined` | Size in bytes, when the server set one |
| `annotations` | `Record<string, unknown> \| undefined` | The block's MCP annotations object, when the server set one |

### `ThinkingConfig`

Controls Claude's thinking/reasoning behavior. Takes precedence over the deprecated `maxThinkingTokens`.

```typescript theme={null}
type ThinkingDisplay = "summarized" | "omitted";

type ThinkingConfig =
  | { type: "adaptive"; display?: ThinkingDisplay } // The model determines when and how much to reason (Opus 4.6+)
  | { type: "enabled"; budgetTokens?: number; display?: ThinkingDisplay } // Fixed thinking token budget
  | { type: "disabled" }; // Turn thinking off where the model and provider allow it
```

For `disabled`, see [where you can't turn thinking off](/docs/en/model-config#where-you-cant-turn-thinking-off).

The optional `display` field controls whether thinking text is returned `"summarized"` or `"omitted"`. On Claude Opus 4.7 and later, the API default is `"omitted"`, so set `"summarized"` to receive thinking content in `thinking` blocks. On providers such as Amazon Bedrock and Google Cloud's Agent Platform, Claude Code doesn't pass `display` for earlier models it recognizes. Those are Opus 4.6, Sonnet 4.6, Haiku 4.5, and earlier models, which use their default.

### `SpawnedProcess`

Interface for custom process spawning (used with `spawnClaudeCodeProcess` option). `ChildProcess` already satisfies this interface.

```typescript theme={null}
interface SpawnedProcess {
  stdin: Writable;
  stdout: Readable;
  readonly killed: boolean;
  readonly exitCode: number | null;
  kill(signal: NodeJS.Signals): boolean;
  on(
    event: "exit",
    listener: (code: number | null, signal: NodeJS.Signals | null) => void
  ): void;
  on(event: "error", listener: (error: Error) => void): void;
  once(
    event: "exit",
    listener: (code: number | null, signal: NodeJS.Signals | null) => void
  ): void;
  once(event: "error", listener: (error: Error) => void): void;
  off(
    event: "exit",
    listener: (code: number | null, signal: NodeJS.Signals | null) => void
  ): void;
  off(event: "error", listener: (error: Error) => void): void;
}
```

### `SpawnOptions`

Options passed to the custom spawn function.

```typescript theme={null}
interface SpawnOptions {
  command: string;
  args: string[];
  cwd?: string;
  env: Record<string, string | undefined>;
  signal: AbortSignal;
}
```

> [!NOTE]
>
> To stop the process after you abort the query, pass the `signal` field as the `signal` option to Node's `spawn()`. If the process runs in a VM or container, tear down the VM or container when the signal fires or the process exits.
>
> After [`Options.abortController`](#options) aborts, the SDK closes the process's stdin so the CLI can shut down cleanly. The SDK aborts the `signal` field up to about two seconds later, or up to seven seconds later on Windows. To react the moment the caller aborts instead, listen on your own `Options.abortController.signal`, which your spawn function can reference from its enclosing scope.

### `McpSetServersResult`

Result of a `setMcpServers()` operation.

```typescript theme={null}
type McpSetServersResult = {
  added: string[];
  removed: string[];
  errors: Record<string, string>;
};
```

The `setMcpServers()` promise resolves after newly added stdio, HTTP, and SSE servers connect or fail, so tools from servers that connected are available on the next turn.

When you call `setMcpServers()`, Claude Code applies these rules:

* **Servers the call doesn't name**: outside a [cloud session](/docs/en/claude-code-on-the-web), Claude Code disconnects the servers an earlier `setMcpServers()` call added and the in-process SDK servers, and lists them in `removed`. Other servers keep running and aren't listed in `removed`, among them the stdio, HTTP, and SSE servers from the [`mcpServers`](#options) option, servers from settings files, and plugin-provided servers.
* **Stdio, HTTP, and SSE servers that an earlier `setMcpServers()` call added**: outside a cloud session, a server you name again with an identical config keeps its connection and tools. It appears in neither `added` nor `removed`. If you pass a changed config, Claude Code reconnects the server using that config and lists it in `added`, not in `removed`.
* **Stdio, HTTP, and SSE servers the call names that no earlier call added**: outside a cloud session, Claude Code adds the server and lists it in `added`, or in `errors` if it refuses the server.
* **In-process SDK servers the call names**: a server already registered through `mcpServers` or an earlier call keeps its running instance and timeout. If you pass a [`tools` policy list](#mcpsdkserverconfigwithinstance) for it, even an empty one, you replace its policies; otherwise they stay. To run a new instance outside a cloud session, omit the server from one call and name it in the next.
* **Built-in servers the CLI started at startup**: if the call names one, Claude Code drops that entry and reports it in `errors`.
* **Stdio, HTTP, or SSE servers that share a name with one from an MCP installation scope such as `.mcp.json`**: under that name the session uses your server's tools rather than the [installation-scope server's](/docs/en/mcp#mcp-installation-scopes). Before Claude Code v2.1.305, Claude Code could disconnect your server and connect the installation-scope server when your app [reloaded plugins](#query-object).

`added` lists the servers Claude Code added or replaced, whether or not they connected. A server that failed to connect appears in both `added` and `errors`, with the failure text under `errors` and a `failed` row in [`mcpServerStatus()`](#methods). Before Claude Code v2.1.257, a server whose connection attempt threw was reported only under `errors`.

An `errors` value starting `Blocked by enterprise` means policy refused the server, not that connecting failed:

* `Blocked by enterprise policy (allowedMcpServers/deniedMcpServers)`: the server isn't in `added`. A [`deniedMcpServers`](/docs/en/managed-mcp#policy-based-control-with-allowlists-and-denylists) entry matches it, or an `allowedMcpServers` list is set and omits it. If that list is in a settings file you load through [`settingSources`](#options), edit the file. If it's in managed settings, ask your administrators to change it.
* `Blocked by enterprise managed policy`: the server is in `added`, with a `failed` row in `mcpServerStatus()`. Ask an administrator which policy blocks it.

### `RewindFilesResult`

Result of a `rewindFiles()` operation.

```typescript theme={null}
type RewindFilesResult = {
  canRewind: boolean;
  error?: string;
  filesChanged?: string[];
  insertions?: number;
  deletions?: number;
  skippedLinks?: number;
};
```

`skippedLinks` counts the tracked paths the rewind [skipped for link safety](/docs/en/errors#restored-the-code-but-skipped-files), such as symlinks. The field requires Claude Code v2.1.216 or later.

### `SDKStatusMessage`

Status update message (for example, compacting).

```typescript theme={null}
type SDKStatusMessage = {
  type: "system";
  subtype: "status";
  status: "compacting" | null;
  permissionMode?: PermissionMode;
  compact_result?: "success" | "failed";
  compact_error?: string;
  uuid: UUID;
  session_id: string;
};
```

### `SDKTaskNotificationMessage`

Notification when a background task completes, fails, or is stopped. Background tasks include `run_in_background` Bash commands, [Monitor](#monitor) watches, and background subagents. For the `run_id` and `ambient` fields, see [`SDKTaskStartedMessage`](#sdktaskstartedmessage), which defines them and their version requirements.

```typescript theme={null}
type SDKTaskNotificationMessage = {
  type: "system";
  subtype: "task_notification";
  task_id: string;
  run_id?: string;
  tool_use_id?: string;
  status: "completed" | "failed" | "stopped";
  reason?: "worker_restart" | "unfinished_at_resume";
  task_type?: string;
  output_file: string;
  summary: string;
  ambient?: boolean;
  usage?: {
    total_tokens: number;
    tool_uses: number;
    duration_ms: number;
  };
  duration_ms?: number;
  resource_links?: SDKMcpResourceLink[];
  uuid: UUID;
  session_id: string;
};
```

To show how long a shell command ran, read the `duration_ms` field outside the `usage` object. Claude Code omits it for a command it couldn't time, such as one that failed to start. Requires Agent SDK v0.3.334 or later.

The `reason` field requires Agent SDK v0.3.273 or later. It says why a resumed Claude Code process closed a task from an earlier process:

* **`worker_restart`**: the process running the task restarted in a Remote Control session or a cloud session, including one on a self-hosted runner. The status is `"stopped"`.
* **`unfinished_at_resume`**: the resumed transcript has no record of the task's end. The status is `"stopped"` or `"failed"`. With this reason, the `task_type` field is `"local_agent"` for a subagent, `"local_workflow"` for a workflow, and absent for a Bash command or Monitor watch. Requires Agent SDK v0.3.337 or later.

When Claude Code [moves a long MCP tool call to the background](/docs/en/mcp#automatic-backgrounding-of-long-tool-calls), the `tool_result` block for that call holds only a placeholder and the call's real result arrives in this notification. Match the notification to the call with `tool_use_id`. On a `completed` notification, `resource_links` lists the files the tool returned by reference as [`SDKMcpResourceLink`](#sdkmcpresourcelink) entries, with the same 50-link and 64 KiB limits as [`tool_use_result.resourceLinks`](#sdkusermessage). Claude Code omits `resource_links` when the result had no links and on notifications for tasks that aren't MCP tool calls. `resource_links` requires Agent SDK v0.3.257 or later.

#### Task notification notices

Claude Code prepends a notice to task notifications that it sends to the model, saying that they're automated events. For the [`scheduled-trigger` subkind](#task-notification-subkinds), Claude Code prepends a different notice that also frames the delivery as an assigned task.

To detect a task-notification turn, check `origin.kind === "task-notification"` on the [`SDKResultMessage`](#sdkresultmessage). To see what raised the notification, read the `origin.subkind` field.

### `SDKToolUseSummaryMessage`

Summary of tool usage in a conversation.

```typescript theme={null}
type SDKToolUseSummaryMessage = {
  type: "tool_use_summary";
  summary: string;
  preceding_tool_use_ids: string[];
  uuid: UUID;
  session_id: string;
};
```

### `SDKHookStartedMessage`

Emitted when a hook begins executing.

Claude Code delivers this message, [`SDKHookProgressMessage`](#sdkhookprogressmessage), and [`SDKHookResponseMessage`](#sdkhookresponsemessage) to the message stream immediately, including while a `SessionStart` or `Setup` hook is still running during session startup. Claude Code v2.1.169 through v2.1.203 delivered these messages in one batch after a `SessionStart` or `Setup` hook completed; v2.1.204 restored live delivery.

If you start the session with [`startup()`](#startup), these messages reach you once you call `.query()` and iterate the result.

```typescript theme={null}
type SDKHookStartedMessage = {
  type: "system";
  subtype: "hook_started";
  hook_id: string;
  hook_name: string;
  hook_event: string;
  uuid: UUID;
  session_id: string;
};
```

### `SDKHookProgressMessage`

Emitted while a hook is running, with stdout/stderr output.

```typescript theme={null}
type SDKHookProgressMessage = {
  type: "system";
  subtype: "hook_progress";
  hook_id: string;
  hook_name: string;
  hook_event: string;
  stdout: string;
  stderr: string;
  output: string;
  uuid: UUID;
  session_id: string;
};
```

### `SDKHookResponseMessage`

Emitted when a hook finishes executing.

```typescript theme={null}
type SDKHookResponseMessage = {
  type: "system";
  subtype: "hook_response";
  hook_id: string;
  hook_name: string;
  hook_event: string;
  output: string;
  stdout: string;
  stderr: string;
  exit_code?: number;
  outcome: "success" | "error" | "cancelled";
  uuid: UUID;
  session_id: string;
};
```

### `SDKToolProgressMessage`

Emitted periodically while a tool is executing to indicate progress.

```typescript theme={null}
type SDKToolProgressMessage = {
  type: "tool_progress";
  tool_use_id: string;
  tool_name: string;
  parent_tool_use_id: string | null;
  elapsed_time_seconds: number;
  task_id?: string;
  heartbeat?: boolean;
  subagent_type?: string;
  subagent_retry?: {
    agent_id: string;
    attempt: number;
    max_retries: number;
    retry_delay_ms: number;
    error_status: number | null;
    error_category: string;
  };
  uuid: UUID;
  session_id: string;
};
```

While a tool call runs in the main conversation, Claude Code emits a `tool_progress` message every 30 seconds with `heartbeat: true`. Each heartbeat carries the tool name and elapsed seconds, so you can distinguish a long-running call from a stalled session. Claude Code doesn't emit heartbeats for tool calls inside a subagent. The `heartbeat` field requires Agent SDK v0.3.214 or later. Before v2.1.257, Claude Code didn't emit heartbeats for a foreground Agent tool call either.

On Agent SDK v0.3.323 or later, a heartbeat whose `tool_use_id` starts with `hook-` comes from a long-running hook, not a tool call. Its `tool_name` is the hook event name, such as `PreToolUse`.

On `tool_progress` messages for the Agent tool other than heartbeats, `subagent_type` names the running subagent type, such as `general-purpose`. `subagent_retry` is present while that subagent waits out an API error backoff, such as a rate limit or overload, with one message per retry attempt. Both fields require Agent SDK v0.3.214 or later.

To render a retry indicator from `subagent_retry`:

* Track the indicator by `parent_tool_use_id`, which is unique per subagent. `tool_use_id` is shared by parallel subagents from one assistant turn, so tracking by it would let one subagent's update clear another's indicator.
* Clear the indicator when a later `tool_progress` for the same `parent_tool_use_id` arrives with neither `subagent_retry` nor `heartbeat: true`, or when the tool's result message arrives. Frames with `heartbeat: true` report liveness only, so keep the indicator when one arrives. `attempt` can exceed `max_retries` under persistent retry, so don't derive clearing from the counters.
* Treat `error_category` as a token for choosing your own message text, not as display text. The values are `rate_limit`, `overloaded`, `authentication_failed`, `server_error`, `cloud_credential_error`, and `unknown`. Handle a value you don't recognize the way you handle `unknown`, because later releases can add values.

### `SDKAuthStatusMessage`

Emitted during authentication flows.

```typescript theme={null}
type SDKAuthStatusMessage = {
  type: "auth_status";
  isAuthenticating: boolean;
  output: string[];
  error?: string;
  uuid: UUID;
  session_id: string;
};
```

### `SDKTaskStartedMessage`

Emitted when a task begins. `task_type` names the kind of task, such as `"local_bash"` for Bash commands and [Monitor](#monitor) watches, `"local_agent"` for subagents, `"mcp_task"` for [background MCP tool calls](/docs/en/mcp#automatic-backgrounding-of-long-tool-calls), or `"remote_agent"`.

```typescript theme={null}
type SDKTaskStartedMessage = {
  type: "system";
  subtype: "task_started";
  task_id: string;
  run_id?: string;
  tool_use_id?: string;
  description: string;
  subagent_type?: string;
  task_type?: string;
  is_backgrounded?: boolean;
  spawn_depth?: number;
  parent_task_id?: string;
  workflow_name?: string;
  prompt?: string;
  ambient?: boolean;
  uuid: UUID;
  session_id: string;
};
```

`run_id` identifies one run of the task. When a task runs again under the same `task_id`, such as a [subagent that Claude resumes](/docs/en/agent-sdk/subagents#resume-subagents), the new run gets a new `run_id`. The field requires Agent SDK v0.3.292 or later. Use it to keep the runs of one task apart:

* **Match messages to a run**: the `task_started`, [`task_progress`](#sdktaskprogressmessage), [`task_updated`](#sdktaskupdatedmessage), and [`task_notification`](#sdktasknotificationmessage) messages of one run carry the same `run_id`. The run's entry in each [`SDKBackgroundTasksChangedMessage`](#sdkbackgroundtaskschangedmessage) carries it too, and so does the [`runId`](#task-notification-subkinds) on the origin of the user message that delivers the run's notification.
* **Detect a late message**: compared as plain strings, the run IDs of one task sort in the order the runs started, so a message whose `run_id` sorts before the run you're showing comes from an earlier run. Treat the value as opaque apart from that comparison.
* **Fall back to `task_id`**: when a message carries no `run_id`, such as the `task_notification` that a resumed session emits to close a task the earlier process started, attribute it by `task_id`.

For example, these three messages, trimmed to their identifying fields, come from a background subagent that Claude resumed once. The two `task_started` messages share a `task_id`, and the notification that ended the first run carries the first run's ID:

```json theme={null}
{"subtype": "task_started", "task_id": "a5c2e8f41b09d7a36", "run_id": "0mubbs7i8-6f0c2d41"}
{"subtype": "task_notification", "task_id": "a5c2e8f41b09d7a36", "run_id": "0mubbs7i8-6f0c2d41", "status": "completed"}
{"subtype": "task_started", "task_id": "a5c2e8f41b09d7a36", "run_id": "0mubc18m1-b7719e05"}
```

`ambient` is `true` for tasks that aren't part of the session's work, such as tasks Claude Code runs for its own operation. Live-update watchers are also ambient, including watchers the user asked for. Exclude ambient tasks from activity indicators. The field requires Agent SDK v0.3.247 or later.

`is_backgrounded` and `spawn_depth` describe how Claude Code started the task. Both fields require Agent SDK v0.3.238 or later.

* `is_backgrounded`: Claude Code sets it on `"local_agent"` and `"local_bash"` tasks. `true` means the task runs in the background. `false` means the task runs in the foreground, and the tool call that started it stays blocked until the task finishes or moves to the background.
* `spawn_depth`: Claude Code sets it on `"local_agent"` tasks only. A subagent that the main thread spawned has depth `1`. A subagent that a depth `1` subagent spawned has depth `2`, and so on.

A [resumed subagent](/docs/en/agent-sdk/subagents#resume-subagents) always reports `is_backgrounded: true`, because Claude Code runs every resumed subagent in the background. When a foreground task moves to the background later, Claude Code reports the new `is_backgrounded` value in a [`task_updated`](#sdktaskupdatedmessage) message rather than sending a second `task_started`.

`parent_task_id` holds the `task_id` of the subagent that launched this task. Use it to group each task under the subagent that started it. Claude Code sets it on subagent, Bash, and [Monitor](#monitor) tasks. The field requires Agent SDK v0.3.292 or later. It is absent when:

* The main thread launched the task
* Claude Code no longer tracks the parent task
* A [teammate](/docs/en/agent-teams) or an agent inside a workflow launched the task

The parent can be a foreground task or one that already ended, so treat an ID you don't recognize as no parent.

### `SDKTaskProgressMessage`

Emitted periodically while a subagent or background task is running. For the `run_id` field, see [`SDKTaskStartedMessage`](#sdktaskstartedmessage), which defines it and its version requirement.

For a subagent task, the `summary` field carries a model-generated progress summary and is populated only when [`agentProgressSummaries`](#options) is enabled. For a [backgrounded MCP tool call](/docs/en/mcp#automatic-backgrounding-of-long-tool-calls), `summary` carries the MCP server's latest reported progress and doesn't depend on that option.

```typescript theme={null}
type SDKTaskProgressMessage = {
  type: "system";
  subtype: "task_progress";
  task_id: string;
  run_id?: string;
  tool_use_id?: string;
  description: string;
  subagent_type?: string;
  usage: {
    total_tokens: number;
    tool_uses: number;
    duration_ms: number;
  };
  last_tool_name?: string;
  summary?: string;
  uuid: UUID;
  session_id: string;
};
```

### `SDKTaskUpdatedMessage`

Emitted when a background task's state changes, such as when it transitions from `running` to `completed`. Merge `patch` into your local task map keyed by `task_id`. The `end_time` field is a Unix epoch timestamp in milliseconds, comparable with `Date.now()`. For the `run_id` field, see [`SDKTaskStartedMessage`](#sdktaskstartedmessage), which defines it and its version requirement.

```typescript theme={null}
type SDKTaskUpdatedMessage = {
  type: "system";
  subtype: "task_updated";
  task_id: string;
  run_id?: string;
  patch: {
    status?: "pending" | "running" | "completed" | "failed" | "killed";
    description?: string;
    end_time?: number;
    total_paused_ms?: number;
    error?: string;
    is_backgrounded?: boolean;
  };
  uuid: UUID;
  session_id: string;
};
```

### `SDKBackgroundTasksChangedMessage`

Emitted whenever the set of live background tasks changes: a task starts, completes, or is killed; a foreground agent is backgrounded; or a task's `description`, `ambient`, or `parent_task_id` field changes. For the `run_id`, `ambient`, and `parent_task_id` fields on each entry, see [`SDKTaskStartedMessage`](#sdktaskstartedmessage), which defines them and their version requirements.

The `tasks` array is the full live set. Replace any cached set with each payload instead of pairing `task_started` and `task_notification` events, so the next membership change corrects any event you missed.

When a task ends, its [`task_updated`](#sdktaskupdatedmessage) and [`task_notification`](#sdktasknotificationmessage) arrive before the `background_tasks_changed` that drops it from the list. Ordering relative to the per-task events is otherwise unspecified.

Nothing is emitted at startup. Reset to an empty set whenever the session's CLI process starts or restarts and let the next membership change repopulate it.

When you send a repeated `initialize` control request to a running session, such as with [`reinitialize()`](#query-object) after a transport gap, Claude Code follows the response with a snapshot of the current live set, even when it is empty. A reconnecting host therefore learns what is running without waiting for the next membership change. Before Agent SDK v0.3.239, Claude Code sent no snapshot after a repeated `initialize`.

Requires Claude Code v2.1.203 or later.

```typescript theme={null}
type SDKBackgroundTasksChangedMessage = {
  type: "system";
  subtype: "background_tasks_changed";
  tasks: {
    task_id: string;
    run_id?: string;
    task_type: string;
    subagent_type?: string;
    description: string;
    parent_task_id?: string;
    ambient?: boolean;
  }[];
  uuid: UUID;
  session_id: string;
};
```

`subagent_type` names the subagent type on entries whose [`task_type`](#sdktaskstartedmessage) is `"local_agent"`, such as `general-purpose` or a custom subagent's name. The field requires Agent SDK v0.3.293 or later.

### `SDKThinkingTokensMessage`

Emitted while Claude is producing a thinking block, including a redacted one. `estimated_tokens` is a running estimate of the thinking tokens generated so far in the current block, and `estimated_tokens_delta` is the increment carried by this frame. Use these estimates for progress display.

When the model or provider reports a breakdown, the final count for the top-level agent loop is the result message's [`usage.output_tokens_details.thinking_tokens`](#usage), which [doesn't include subagent tokens](/docs/en/agent-sdk/cost-tracking#get-the-total-cost-of-a-query).

Requires Claude Code v2.1.153 or later.

```typescript theme={null}
type SDKThinkingTokensMessage = {
  type: "system";
  subtype: "thinking_tokens";
  estimated_tokens: number;
  estimated_tokens_delta: number;
  user_message_uuid?: string;
  uuid: UUID;
  session_id: string;
};
```

### `SDKSessionStateChangedMessage`

Emitted when Claude Code reports the session's state. To receive these messages, set [`CLAUDE_CODE_EMIT_SESSION_STATE_EVENTS=1`](/docs/en/env-vars#variables). Claude Code can report the same state more than once, so read a message as the session's current state rather than as a transition.

The `state` field carries one of these values:

* `running`: the session is working.
* `idle`: Claude Code is waiting for your next prompt.
* `requires_action`: the session is blocked on an answer to a request it sent your host, such as a permission prompt.

A turn's `idle` message and its `result` message can arrive in either order. To change whether `idle` waits for background work such as a background subagent or a [workflow](/docs/en/workflows) run, see [`CLAUDE_CODE_BG_TASKS_REPORT_RUNNING`](/docs/en/env-vars#variables).

```typescript theme={null}
type SDKSessionStateChangedMessage = {
  type: "system";
  subtype: "session_state_changed";
  state: "idle" | "running" | "requires_action";
  uuid: UUID;
  session_id: string;
};
```

### `SDKFilesPersistedEvent`

Emitted when file checkpoints are persisted to disk.

```typescript theme={null}
type SDKFilesPersistedEvent = {
  type: "system";
  subtype: "files_persisted";
  files: { filename: string; file_id: string }[];
  failed: { filename: string; error: string }[];
  processed_at: string;
  uuid: UUID;
  session_id: string;
};
```

### `SDKRateLimitEvent`

Emitted when the session encounters a rate limit.

```typescript theme={null}
type SDKRateLimitEvent = {
  type: "rate_limit_event";
  rate_limit_info: {
    status: "allowed" | "allowed_warning" | "rejected";
    resetsAt?: number;
    utilization?: number;
    errorCode?: "credits_required";
    canUserPurchaseCredits?: boolean;
    hasChargeableSavedPaymentMethod?: boolean;
    overageEnabled?: boolean;
  };
  uuid: UUID;
  session_id: string;
};
```

When `errorCode` is `"credits_required"`, the rejection is from a claude.ai subscription whose included usage is exhausted, and the session cannot continue until the user buys usage credits. `canUserPurchaseCredits` indicates whether the authenticated user can buy credits for the account, and `hasChargeableSavedPaymentMethod` indicates whether a saved payment method is on file. All three fields are absent on rate-limit events that are not credits-required rejections. Requires Claude Code v2.1.181 or later.

On a warning about a plan usage limit, where `status` is `"allowed_warning"`, `overageEnabled` reports whether the account has [usage credits](/docs/en/costs#add-usage-credits-to-your-subscription) turned on. Requires Claude Code v2.1.295 or later.

### `SDKLocalCommandOutputMessage`

Claude Code doesn't emit this message type. When you send a command such as `/context` or `/usage` as a prompt, its output arrives as an [`SDKAssistantMessage`](#sdkassistantmessage).

```typescript theme={null}
type SDKLocalCommandOutputMessage = {
  type: "system";
  subtype: "local_command_output";
  content: string;
  uuid: UUID;
  session_id: string;
};
```

### `SDKCommandsChangedMessage`

Emitted when the set of available commands changes mid-session, such as when Claude Code discovers skills as the agent enters a subdirectory. The `commands` array is the full updated list, so replace any cached command list with this payload. Calling [`supportedCommands()`](#query-object) after this message returns the same updated list, because the method tracks the latest push; this requires Agent SDK v0.3.216 or later. In earlier SDK versions, `supportedCommands()` returns the snapshot captured at initialization and never reflects mid-session changes.

Claude Code also emits this message when an MCP server's [prompts](/docs/en/mcp#use-mcp-prompts-as-commands) join or leave the list, for example when a server finishes connecting after the session starts. This requires Claude Code v2.1.281 or later.

```typescript theme={null}
type SDKCommandsChangedMessage = {
  type: "system";
  subtype: "commands_changed";
  commands: SlashCommand[];
  uuid: UUID;
  session_id: string;
};
```

### `SDKPromptSuggestionMessage`

Emitted after a turn when [`promptSuggestions`](#options) is enabled and Claude Code generated a suggestion for that turn. Contains the predicted next user prompt. For the turns that get none, see [When Claude Code skips suggestions](/docs/en/interactive-mode#when-claude-code-skips-suggestions).

```typescript theme={null}
type SDKPromptSuggestionMessage = {
  type: "prompt_suggestion";
  suggestion: string;
  uuid: UUID;
  session_id: string;
};
```

### `SDKConversationResetMessage`

Emitted when the session's conversation is replaced without ending the session. In a `query()` call, only `/clear` and its aliases produce this message. Mount an empty transcript under `new_conversation_id` and discard any cached session title.

```typescript theme={null}
type SDKConversationResetMessage = {
  type: "conversation_reset";
  new_conversation_id: UUID;
  uuid: UUID;
  session_id: string;
  trigger?: "clear" | "plan_mode_exit" | "fresh_session" | "onboarding";
  user_message_uuid?: string;
  timestamp?: string;
};
```

The optional fields describe the reset:

* `trigger`: what discarded the conversation. Reset your transcript on every `conversation_reset` message, including one where this field is absent or carries a value you don't recognize.
* `user_message_uuid`: the `uuid` of the user message that carried the `/clear`. Use it to match the reset to that message.
* `timestamp`: when the reset happened, as an ISO 8601 string in UTC. Use it for display, not for ordering messages.

The `trigger`, `user_message_uuid`, and `timestamp` fields require Claude Code v2.1.281 or later.

The SDK's published typings declare `SDKConversationResetMessage` in Claude Code v2.1.203 and later. Before v2.1.203, `SDKMessage` referenced the type without declaring it, so narrowing on `type === "conversation_reset"` failed to typecheck when `skipLibCheck` was disabled.

### `BUILTIN_TOOL_NAMES` and `LEGACY_TOOL_NAME_ALIASES`

Use these two constants to check tool names that your application's users enter. Both spell each name the way you write it in permission rules, hook matchers, and the `tools` and `disallowedTools` options. Import them from `@anthropic-ai/claude-agent-sdk` or from `@anthropic-ai/claude-agent-sdk/core`. They require Agent SDK v0.3.301 or later and are alpha.

The SDK's type declarations give `BUILTIN_TOOL_NAMES` a readonly tuple type and `LEGACY_TOOL_NAME_ALIASES` a string-to-string record type:

```typescript theme={null}
const BUILTIN_TOOL_NAMES: readonly ["Agent", /* ...more names... */ "Write"];
const LEGACY_TOOL_NAME_ALIASES: Readonly<Record<string, string>>;
```

* **`BUILTIN_TOOL_NAMES`**: names of Claude Code's built-in tools in alphabetical order, such as `Agent`, `Bash`, and `Read`. MCP tool names aren't included. Because the type is a tuple of string literals, `(typeof BUILTIN_TOOL_NAMES)[number]` gives you a union type of the names
* **`LEGACY_TOOL_NAME_ALIASES`**: earlier tool names that permission rules, hook matchers, and the `tools` and `disallowedTools` options still accept. Each key is an earlier name and its value is the current one: for example, `Task` maps to `Agent`, and `KillShell` and `KillBash` map to `TaskStop`

You can confirm a name with either of two tests: `BUILTIN_TOOL_NAMES` includes it, or `Object.hasOwn(LEGACY_TOOL_NAME_ALIASES, name)` returns `true`. A name that fails both can still be valid, because `BUILTIN_TOOL_NAMES` leaves out MCP tools and some built-in tools. If you build a deny list from `BUILTIN_TOOL_NAMES`, Claude can still use the tools the constant leaves out. To deny every tool, set [`disallowedTools: ["*"]`](/docs/en/agent-sdk/permissions#allow-and-deny-rules) instead.

Finding a name in `BUILTIN_TOOL_NAMES` doesn't tell you the session has that tool: `TodoWrite` is listed even though it's [disabled by default](/docs/en/tools-reference). To see which tools a session has, read the `tools` array of its [`SDKSystemMessage`](#sdksystemmessage). That array includes MCP tools and lists the Agent tool as `Task`, so map each name through `LEGACY_TOOL_NAME_ALIASES` before comparing it with `BUILTIN_TOOL_NAMES`.

### `AbortError`

Custom error class for abort operations.

```typescript theme={null}
class AbortError extends Error {}
```

`AbortError` is the only error class in the SDK's typed API. Other failures, such as the Claude Code process exiting or failing to launch, reject the message iteration with errors that carry no SDK class to match on. [Troubleshooting](/docs/en/agent-sdk/troubleshooting) keys those errors by message, with the cause and fix for each.

## Sandbox Configuration

### `SandboxSettings`

Configuration for sandbox behavior. Use this to enable command sandboxing and configure network restrictions programmatically.

```typescript theme={null}
type SandboxSettings = {
  enabled?: boolean;
  failIfUnavailable?: boolean;
  autoAllowBashIfSandboxed?: boolean;
  excludedCommands?: string[];
  allowUnsandboxedCommands?: boolean;
  network?: SandboxNetworkConfig;
  filesystem?: SandboxFilesystemConfig;
  ignoreViolations?: Record<string, string[]>;
  enableWeakerNestedSandbox?: boolean;
  allowNestedUserNamespaces?: boolean;
  ripgrep?: { command: string; args?: string[] };
};
```

| Property | Type | Default | Description |
| :- | :- | :- | :- |
| `enabled` | `boolean` | `false` | Enable sandbox mode for command execution |
| `failIfUnavailable` | `boolean` | `true` | Stop at startup if `enabled` is `true` but the sandbox fails its [startup check](/docs/en/settings-reference#sandbox-failifunavailable). Set `false` to fall back to unsandboxed execution with a warning on stderr |
| [`autoAllowBashIfSandboxed`](/docs/en/settings-reference#sandbox-autoallowbashifsandboxed) | `boolean` | `false` | Auto-approve Bash commands when sandbox is enabled. The `false` default requires Agent SDK v0.3.324 or later |
| `excludedCommands` | `string[]` | `[]` | Commands that bypass sandbox restrictions, such as `['docker *']`. These run unsandboxed automatically without model involvement; [`sandbox.excludedCommands`](/docs/en/settings-reference#sandbox-excludedcommands) covers when an entry applies |
| `allowUnsandboxedCommands` | `boolean` | `true` | Allow the model to request running commands outside the sandbox. When `true`, the model can set `dangerouslyDisableSandbox` in tool input, which falls back to the [permissions system](#permissions-fallback-for-unsandboxed-commands) |
| `network` | [`SandboxNetworkConfig`](#sandboxnetworkconfig) | `undefined` | Network-specific sandbox configuration |
| `filesystem` | [`SandboxFilesystemConfig`](#sandboxfilesystemconfig) | `undefined` | Filesystem-specific sandbox configuration for read/write restrictions |
| `ignoreViolations` | `Record<string, string[]>` | `undefined` | Violations to leave out of the sandbox's violation report. Each key matches part of a command, or `*` for every command, and each value lists text to match in a violation line: `{ "*": ['/etc/hosts'] }` hides violations that mention `/etc/hosts`. See [`sandbox.ignoreViolations`](/docs/en/settings-reference#sandbox-ignoreviolations) |
| `enableWeakerNestedSandbox` | `boolean` | `false` | Enable a weaker nested sandbox for compatibility |
| `allowNestedUserNamespaces` | `boolean` | `false` | Let sandboxed commands on Linux and WSL2 create user namespaces. Before you set it to `true`, read [`sandbox.allowNestedUserNamespaces`](/docs/en/settings-reference#sandbox-allownestedusernamespaces), which covers the tools that need it and how it loosens Bash sandboxing. Requires Claude Code v2.1.305 or later |
| `ripgrep` | `{ command: string; args?: string[] }` | `undefined` | Custom ripgrep binary configuration for sandbox environments |

> [!NOTE]
>
> The sandbox depends on platform support. On Linux, it also needs tools like `bubblewrap` and `socat`.
>
> When an enabled sandbox fails its [startup check](/docs/en/settings-reference#sandbox-failifunavailable), `query()` reports a `result` message with these fields:
>
> * **`subtype`**: `"error_during_execution"`
> * **`errors`**: the reason
>
> A single message `query()` call [throws after yielding the error result](/docs/en/agent-sdk/agent-loop#handle-the-result), so wrap the loop in a try block to continue past the failure.
>
> To run unsandboxed instead, set `failIfUnavailable: false`.

#### Example usage

```typescript theme={null}
import { query } from "@anthropic-ai/claude-agent-sdk";

try {
  for await (const message of query({
    prompt: "Build and test my project",
    options: {
      sandbox: {
        enabled: true,
        autoAllowBashIfSandboxed: true,
        network: {
          allowLocalBinding: true
        }
      }
    }
  })) {
    if ("result" in message) console.log(message.result);
  }
} catch (error) {
  // A single-shot query() throws after yielding an error result,
  // such as when the sandbox can't start (failIfUnavailable defaults to true).
  console.log(`Session ended with an error: ${error}`);
}
```

> [!WARNING]
>
> **Unix socket security:** The `allowUnixSockets` option can grant access to system services that reach outside the sandbox. For example, allowing `/var/run/docker.sock` effectively grants full host system access through the Docker API, bypassing sandbox isolation. Only allow Unix sockets that are strictly necessary and understand the security implications of each.

### `SandboxNetworkConfig`

Network-specific configuration for sandbox mode. These settings apply to sandboxed Bash commands when `enabled` is `true` in the parent [`SandboxSettings`](#sandboxsettings). They do not restrict the WebFetch tool, which uses [permission rules](/docs/en/permissions#webfetch) instead.

```typescript theme={null}
type SandboxNetworkConfig = {
  allowedDomains?: string[];
  deniedDomains?: string[];
  strictAllowlist?: boolean;
  allowManagedDomainsOnly?: boolean;
  allowLocalBinding?: boolean;
  allowUnixSockets?: string[];
  allowAllUnixSockets?: boolean;
  httpProxyPort?: number;
  socksProxyPort?: number;
};
```

| Property | Type | Default | Description |
| :- | :- | :- | :- |
| `allowedDomains` | `string[]` | `[]` | Domain names that sandboxed processes can access [without approval](/docs/en/sandbox-reference#hosts-outside-your-allowed-domains) |
| `deniedDomains` | `string[]` | `[]` | Domain names that sandboxed processes cannot access. Takes precedence over `allowedDomains` |
| `strictAllowlist` | `boolean` | `false` | Deny sandboxed commands access to hosts outside the [network allowlist](/docs/en/sandbox-setup#network-isolation) instead of prompting. In-process tools such as WebFetch aren't gated by it. Only honored from user, managed, or CLI `--settings` settings; project settings are ignored. Requires Claude Code v2.1.219 or later |
| `allowManagedDomainsOnly` | `boolean` | `false` | Managed-settings only. When set in [managed settings](/docs/en/managed-settings), only `allowedDomains` entries and `WebFetch(domain:...)` allow rules from managed settings are honored, and allow entries from user, project, or local settings are ignored. From the SDK, pass it through the [`managedSettings`](#options) option |
| `allowLocalBinding` | `boolean` | `false` | On macOS, allow processes such as dev servers to listen on ports and connect to localhost |
| `allowUnixSockets` | `string[]` | `[]` | macOS only: Unix socket paths that processes can access, such as the Docker socket |
| `allowAllUnixSockets` | `boolean` | `false` | Allow access to all Unix sockets, and on Linux to VM sockets (`AF_VSOCK`) |
| `httpProxyPort` | `number` | `undefined` | HTTP proxy port for network requests |
| `socksProxyPort` | `number` | `undefined` | SOCKS proxy port for network requests |

> [!NOTE]
>
> The built-in sandbox proxy enforces `allowedDomains` based on the requested hostname. By default, the proxy doesn't terminate or inspect TLS traffic, so techniques such as [domain fronting](https://en.wikipedia.org/wiki/Domain_fronting) can potentially bypass `allowedDomains`. See [Sandboxing security limitations](/docs/en/sandbox-reference#sandbox-network-proxy) for details and [Secure deployment](/docs/en/agent-sdk/secure-deployment#traffic-forwarding) for configuring a TLS-terminating proxy.

### `SandboxFilesystemConfig`

Filesystem-specific configuration for sandbox mode.

```typescript theme={null}
type SandboxFilesystemConfig = {
  allowWrite?: string[];
  denyWrite?: string[];
  denyRead?: string[];
  allowRead?: string[];
};
```

| Property | Type | Default | Description |
| :- | :- | :- | :- |
| `allowWrite` | `string[]` | `[]` | File path patterns to allow write access to |
| `denyWrite` | `string[]` | `[]` | File path patterns to deny write access to. To block sandboxed writes to a file in the session's working directory, list its absolute path. |
| `denyRead` | `string[]` | `[]` | File path patterns to deny read access to |
| [`allowRead`](/docs/en/settings-reference#sandbox-filesystem-allowread) | `string[]` | `[]` | File path patterns to re-open for reading inside a `denyRead` path. If you set `denyRead` in the `sandbox` option, set `allowRead` in the same option |

### Permissions Fallback for Unsandboxed Commands

When the `allowUnsandboxedCommands` option is enabled, the model can request to run commands outside the sandbox by setting `dangerouslyDisableSandbox: true` in the tool input. Claude Code [evaluates permissions](/docs/en/agent-sdk/permissions#how-permissions-are-evaluated) for these requests, and some skip your `canUseTool` handler. For example, Claude Code skips the handler when an [allow rule like `Bash(curl *)`](/docs/en/sandbox-setup#the-unsandboxed-retry-escape-hatch) approves the command.

Your `excludedCommands` entries instead take a call out of the sandbox with no model involvement; [`sandbox.excludedCommands`](/docs/en/settings-reference#sandbox-excludedcommands) covers when an entry applies.

This example's handler denies the unsandboxed Bash requests it receives unless your `isCommandAuthorized` function approves them:

```typescript theme={null}
import { query } from "@anthropic-ai/claude-agent-sdk";

for await (const message of query({
  prompt: "Deploy my application",
  options: {
    sandbox: {
      enabled: true,
      allowUnsandboxedCommands: true // Model can request unsandboxed execution
    },
    permissionMode: "default",
    canUseTool: async (tool, input) => {
      // Check if the model is requesting to bypass the sandbox
      if (tool === "Bash" && input.dangerouslyDisableSandbox) {
        // The model is requesting to run this command outside the sandbox
        console.log(`Unsandboxed command requested: ${input.command}`);

        if (isCommandAuthorized(input.command)) {
          return { behavior: "allow" as const, updatedInput: input };
        }
        return {
          behavior: "deny" as const,
          message: "Command not authorized for unsandboxed execution"
        };
      }
      return { behavior: "allow" as const, updatedInput: input };
    }
  }
})) {
  if ("result" in message) console.log(message.result);
}
```

> [!WARNING]
>
> Commands running with `dangerouslyDisableSandbox: true` have full system access. Ensure your `canUseTool` handler validates these requests carefully.
>
> If `permissionMode` is set to `bypassPermissions` and `allowUnsandboxedCommands` is enabled, the model can autonomously execute commands outside the sandbox without approval prompts, apart from the [actions no mode auto-approves](/docs/en/permission-modes#actions-no-mode-auto-approves). This combination effectively allows the model to escape sandbox isolation silently.

## See also

* [SDK overview](/docs/en/agent-sdk/overview) - General SDK concepts
* [Python SDK reference](/docs/en/agent-sdk/python) - Python SDK documentation
* [CLI reference](/docs/en/cli-reference) - Command-line interface
* [Common workflows](/docs/en/common-workflows) - Step-by-step guides