# TypeScript SDK V2 session API (removed)
Source: https://code.claude.com/docs/en/agent-sdk/typescript-v2-preview

Reference for the removed V2 TypeScript Agent SDK session API, with session-based send/stream patterns for multi-turn conversations.

> [!WARNING]
>
> The V2 session API is no longer supported. TypeScript Agent SDK 0.3.142 removes `unstable_v2_createSession`, `unstable_v2_resumeSession`, `unstable_v2_prompt`, and the `SDKSession` and `SDKSessionOptions` types.
>
> To migrate, use the [`query()` API](/docs/en/agent-sdk/typescript#query) and the [session options](/docs/en/agent-sdk/sessions) it accepts. Pass an `AsyncIterable<SDKUserMessage>` for multi-turn conversations, or `options.resume` to continue a saved session. This page is kept for reference if you maintain code on Agent SDK 0.2.x or earlier.

V2 was an experimental session API that removed the need for async generators and yield coordination. Instead of managing generator state across turns, each turn was a separate `send()`/`stream()` cycle. The API surface reduced to creating a session, sending a message, and streaming the response:

* `createSession()` / `resumeSession()`: Start or continue a conversation
* `session.send()`: Send a message
* `session.stream()`: Get the response

## Installation

Agent SDK 0.2.x is the last version that includes the V2 interface. The package version jumped from 0.2.x directly to 0.3.142, so the removal version above and the install pin below describe the same boundary. To install the last V2-compatible release, pin the major and minor version:

```bash theme={null}
npm install @anthropic-ai/claude-agent-sdk@0.2
```

> [!NOTE]
>
> The SDK bundles a native Claude Code binary for your platform as an optional dependency, so most installs need no separate Claude Code install. See the [quickstart's install note](/docs/en/agent-sdk/quickstart) for the installs that need one.

## Quick start

### One-shot prompt

For simple single-turn queries where you don't need to maintain a session, use `unstable_v2_prompt()`. This example sends a math question and logs the answer:

```typescript theme={null}
import { unstable_v2_prompt } from "@anthropic-ai/claude-agent-sdk";

const result = await unstable_v2_prompt("What is 2 + 2?", {
  model: "claude-opus-4-7"
});
if (result.subtype === "success") {
  console.log(result.result);
}
```

<details>
  <summary>See the same operation in V1</summary>

  ```typescript theme={null}
  import { query } from "@anthropic-ai/claude-agent-sdk";

  const q = query({
    prompt: "What is 2 + 2?",
    options: { model: "claude-opus-4-7" }
  });

  for await (const msg of q) {
    if (msg.type === "result" && msg.subtype === "success") {
      console.log(msg.result);
    }
  }
  ```
</details>

### Basic session

For interactions beyond a single prompt, create a session. V2 separates sending and streaming into distinct steps:

* `send()` dispatches your message
* `stream()` streams back the response

This explicit separation makes it easier to add logic between turns (like processing responses before sending follow-ups).

The example below creates a session, sends "Hello!" to Claude, and prints the text response. It uses [`await using`](https://www.typescriptlang.org/docs/handbook/release-notes/typescript-5-2.html#using-declarations-and-explicit-resource-management) (TypeScript 5.2+) to automatically close the session when the block exits. You can also call `session.close()` manually.

```typescript theme={null}
import { unstable_v2_createSession } from "@anthropic-ai/claude-agent-sdk";

await using session = unstable_v2_createSession({
  model: "claude-opus-4-7"
});

await session.send("Hello!");
for await (const msg of session.stream()) {
  // Filter for assistant messages to get human-readable output
  if (msg.type === "assistant") {
    const text = msg.message.content
      .filter((block) => block.type === "text")
      .map((block) => block.text)
      .join("");
    console.log(text);
  }
}
```

<details>
  <summary>See the same operation in V1</summary>

  In V1, both input and output flow through a single async generator. For a basic prompt this looks similar, but adding multi-turn logic requires restructuring to use an input generator.

  ```typescript theme={null}
  import { query } from "@anthropic-ai/claude-agent-sdk";

  const q = query({
    prompt: "Hello!",
    options: { model: "claude-opus-4-7" }
  });

  for await (const msg of q) {
    if (msg.type === "assistant") {
      const text = msg.message.content
        .filter((block) => block.type === "text")
        .map((block) => block.text)
        .join("");
      console.log(text);
    }
  }
  ```
</details>

### Multi-turn conversation

Sessions persist context across multiple exchanges. To continue a conversation, call `send()` again on the same session. Claude remembers the previous turns.

This example asks a math question, then asks a follow-up that references the previous answer:

```typescript theme={null}
import { unstable_v2_createSession } from "@anthropic-ai/claude-agent-sdk";

await using session = unstable_v2_createSession({
  model: "claude-opus-4-7"
});

// Turn 1
await session.send("What is 5 + 3?");
for await (const msg of session.stream()) {
  // Filter for assistant messages to get human-readable output
  if (msg.type === "assistant") {
    const text = msg.message.content
      .filter((block) => block.type === "text")
      .map((block) => block.text)
      .join("");
    console.log(text);
  }
}

// Turn 2
await session.send("Multiply that by 2");
for await (const msg of session.stream()) {
  if (msg.type === "assistant") {
    const text = msg.message.content
      .filter((block) => block.type === "text")
      .map((block) => block.text)
      .join("");
    console.log(text);
  }
}
```

<details>
  <summary>See the same operation in V1</summary>

  ```typescript theme={null}
  import { query } from "@anthropic-ai/claude-agent-sdk";

  // Must create an async iterable to feed messages
  async function* createInputStream() {
    yield {
      type: "user",
      session_id: "",
      message: { role: "user", content: [{ type: "text", text: "What is 5 + 3?" }] },
      parent_tool_use_id: null
    };
    // Must coordinate when to yield next message
    yield {
      type: "user",
      session_id: "",
      message: { role: "user", content: [{ type: "text", text: "Multiply by 2" }] },
      parent_tool_use_id: null
    };
  }

  const q = query({
    prompt: createInputStream(),
    options: { model: "claude-opus-4-7" }
  });

  for await (const msg of q) {
    if (msg.type === "assistant") {
      const text = msg.message.content
        .filter((block) => block.type === "text")
        .map((block) => block.text)
        .join("");
      console.log(text);
    }
  }
  ```
</details>

### Session resume

If you have a session ID from a previous interaction, you can resume it later. This is useful for long-running workflows or when you need to persist conversations across application restarts.

This example creates a session, stores its ID, closes it, then resumes the conversation:

```typescript theme={null}
import {
  unstable_v2_createSession,
  unstable_v2_resumeSession,
  type SDKMessage
} from "@anthropic-ai/claude-agent-sdk";

// Helper to extract text from assistant messages
function getAssistantText(msg: SDKMessage): string | null {
  if (msg.type !== "assistant") return null;
  return msg.message.content
    .filter((block) => block.type === "text")
    .map((block) => block.text)
    .join("");
}

// Create initial session and have a conversation
const session = unstable_v2_createSession({
  model: "claude-opus-4-7"
});

await session.send("Remember this number: 42");

// Get the session ID from any received message
let sessionId: string | undefined;
for await (const msg of session.stream()) {
  sessionId = msg.session_id;
  const text = getAssistantText(msg);
  if (text) console.log("Initial response:", text);
}

console.log("Session ID:", sessionId);
session.close();

// Later: resume the session using the stored ID
await using resumedSession = unstable_v2_resumeSession(sessionId!, {
  model: "claude-opus-4-7"
});

await resumedSession.send("What number did I ask you to remember?");
for await (const msg of resumedSession.stream()) {
  const text = getAssistantText(msg);
  if (text) console.log("Resumed response:", text);
}
```

<details>
  <summary>See the same operation in V1</summary>

  ```typescript theme={null}
  import { query } from "@anthropic-ai/claude-agent-sdk";

  // Create initial session
  const initialQuery = query({
    prompt: "Remember this number: 42",
    options: { model: "claude-opus-4-7" }
  });

  // Get session ID from any message
  let sessionId: string | undefined;
  for await (const msg of initialQuery) {
    sessionId = msg.session_id;
    if (msg.type === "assistant") {
      const text = msg.message.content
        .filter((block) => block.type === "text")
        .map((block) => block.text)
        .join("");
      console.log("Initial response:", text);
    }
  }

  console.log("Session ID:", sessionId);

  // Later: resume the session
  const resumedQuery = query({
    prompt: "What number did I ask you to remember?",
    options: {
      model: "claude-opus-4-7",
      resume: sessionId
    }
  });

  for await (const msg of resumedQuery) {
    if (msg.type === "assistant") {
      const text = msg.message.content
        .filter((block) => block.type === "text")
        .map((block) => block.text)
        .join("");
      console.log("Resumed response:", text);
    }
  }
  ```
</details>

### Cleanup

Sessions can be closed manually or automatically using [`await using`](https://www.typescriptlang.org/docs/handbook/release-notes/typescript-5-2.html#using-declarations-and-explicit-resource-management), a TypeScript 5.2+ feature for automatic resource cleanup. If you're using an older TypeScript version or encounter compatibility issues, use manual cleanup instead.

The examples below show only the cleanup pattern and don't send any messages, so running them produces no output.

**Automatic cleanup (TypeScript 5.2+):**

```typescript theme={null}
import { unstable_v2_createSession } from "@anthropic-ai/claude-agent-sdk";

await using session = unstable_v2_createSession({
  model: "claude-opus-4-7"
});
// Session closes automatically when the block exits
```

**Manual cleanup:**

```typescript theme={null}
import { unstable_v2_createSession } from "@anthropic-ai/claude-agent-sdk";

const session = unstable_v2_createSession({
  model: "claude-opus-4-7"
});
// ... use the session ...
session.close();
```

## API reference

### `unstable_v2_createSession()`

Creates a new session for multi-turn conversations.

```typescript theme={null}
function unstable_v2_createSession(options: {
  model: string;
  // Additional options supported
}): SDKSession;
```

### `unstable_v2_resumeSession()`

Resumes an existing session by ID.

```typescript theme={null}
function unstable_v2_resumeSession(
  sessionId: string,
  options: {
    model: string;
    // Additional options supported
  }
): SDKSession;
```

### `unstable_v2_prompt()`

One-shot convenience function for single-turn queries.

```typescript theme={null}
function unstable_v2_prompt(
  prompt: string,
  options: {
    model: string;
    // Additional options supported
  }
): Promise<SDKResultMessage>;
```

### SDKSession interface

```typescript theme={null}
interface SDKSession {
  readonly sessionId: string;
  send(message: string | SDKUserMessage): Promise<void>;
  stream(): AsyncGenerator<SDKMessage, void>;
  close(): void;
}
```

## Feature availability

The V2 session API does not support every V1 feature. The following require the [V1 SDK](/docs/en/agent-sdk/typescript):

* Session forking (`forkSession` option)
* Some advanced streaming input patterns

## See also

* [TypeScript SDK reference (V1)](/docs/en/agent-sdk/typescript) - Full V1 SDK documentation
* [SDK overview](/docs/en/agent-sdk/overview) - General SDK concepts
* [V2 examples on GitHub](https://github.com/anthropics/claude-agent-sdk-demos/tree/main/hello-world-v2) - Working code examples