# Handle approvals and user input
Source: https://code.claude.com/docs/en/agent-sdk/user-input

Surface Claude's approval requests and clarifying questions to users, then return their decisions to the SDK.

While working on a task, Claude sometimes needs to check in with users. It might need permission before deleting files, or need to ask which database to use for a new project. Your application needs to surface these requests to users so Claude can continue with their input.

## Detect when Claude needs input

To receive Claude's approval requests and questions, pass a `canUseTool` callback in your query options.

This example registers a callback whose arguments include the tool name and input:

```python Python theme={null}
from claude_agent_sdk import ClaudeAgentOptions


async def handle_tool_request(tool_name, input_data, context):
    # Prompt user and return allow or deny
    ...


options = ClaudeAgentOptions(can_use_tool=handle_tool_request)
```

```typescript TypeScript theme={null}
import type { CanUseTool } from "@anthropic-ai/claude-agent-sdk";

const handleToolRequest: CanUseTool = async (toolName, input, options) => {
  // options includes { signal: AbortSignal, suggestions?: PermissionUpdate[] }
  // Prompt the user here, then return allow or deny
  return { behavior: "deny", message: "User declined" };
};

const options = { canUseTool: handleToolRequest };
```

To tell requests apart, check the tool name that your callback receives, for example:

* **A tool such as `"Bash"` or `"Write"`**: Claude made a call that the [permission flow](/docs/en/agent-sdk/permissions#how-permissions-are-evaluated) hasn't already approved or denied. See [Handle tool approval requests](#handle-tool-approval-requests).
* **`"AskUserQuestion"`**: Claude is asking the user a question. See [Handle clarifying questions](#handle-clarifying-questions).
* **`"SandboxNetworkAccess"`**: a [sandboxed command](/docs/en/sandboxing) needs network access. To see which host it needs, read the `host` field from the input argument.

> [!WARNING]
>
> **An earlier step can allow or deny a call before `canUseTool` runs.** The [permission evaluation flow](/docs/en/agent-sdk/permissions#how-permissions-are-evaluated) checks deny rules, the permission mode, and allow rules before your callback.
>
> To check calls that run without your callback, such as file reads inside your [working directories](/docs/en/permissions#working-directories), use a [`PreToolUse` hook](/docs/en/agent-sdk/hooks), which can allow, deny, or modify them.

A tool call that needs approval or an answer waits until your callback returns. If a user might take longer to respond than your process can reasonably stay running, register a [`PreToolUse` hook](/docs/en/agent-sdk/hooks) that returns the [`defer` decision](/docs/en/hooks#defer-a-tool-call-for-later) instead. Once the turn ends with the `tool_deferred` stop reason, the process can exit and resume later from the persisted session.

To send external notifications when a tool call is waiting for approval, use the [`PermissionRequest` hook](/docs/en/agent-sdk/hooks#available-hooks).

## Handle tool approval requests

Once you've passed a `canUseTool` callback in your query options, it fires when Claude wants to use a tool that nothing earlier in the permission flow has approved. In some configurations, such as `dontAsk` mode, Claude Code doesn't call it; the last step of [How permissions are evaluated](/docs/en/agent-sdk/permissions#how-permissions-are-evaluated) lists them and says what happens to the call instead.

Your callback receives three arguments:

| Argument | Description |
| - | - |
| `toolName` | The name of the tool Claude wants to use (for example, `"Bash"`, `"Write"`, `"Edit"`) |
| `input` | The parameters Claude is passing to the tool. Contents vary by tool. |
| `options` (TS) / `context` (Python) | Additional context including optional `suggestions` (proposed `PermissionUpdate` entries to avoid re-prompting) and a cancellation signal. In TypeScript, `signal` is an `AbortSignal`; in Python, the signal field is reserved for future use. See [`ToolPermissionContext`](/docs/en/agent-sdk/python#toolpermissioncontext) for Python. |

The `input` object contains tool-specific parameters. Common examples:

| Tool | Input fields |
| - | - |
| `Bash` | `command`, `description`, `timeout` |
| `Write` | `file_path`, `content` |
| `Edit` | `file_path`, `old_string`, `new_string` |
| `Read` | `file_path`, `offset`, `limit` |

See the SDK reference for input schemas: [Python](/docs/en/agent-sdk/python#tool-input%2Foutput-types) | [TypeScript](/docs/en/agent-sdk/typescript#tool-input-types).

You can display this information to the user so they can decide whether to allow or reject the action, then return the appropriate response.

The following example asks Claude to create and delete a test file. When Claude attempts each operation, the callback prints the tool request to the terminal and prompts for y/n approval.

```python Python theme={null}
import asyncio

from claude_agent_sdk import ClaudeAgentOptions, ResultMessage, query
from claude_agent_sdk.types import (
    PermissionResultAllow,
    PermissionResultDeny,
    ToolPermissionContext,
)


async def can_use_tool(
    tool_name: str, input_data: dict, context: ToolPermissionContext
) -> PermissionResultAllow | PermissionResultDeny:
    # Display the tool request
    print(f"\nTool: {tool_name}")
    if tool_name == "Bash":
        print(f"Command: {input_data.get('command')}")
        if input_data.get("description"):
            print(f"Description: {input_data.get('description')}")
    else:
        print(f"Input: {input_data}")

    # Get user approval
    response = input("Allow this action? (y/n): ")

    # Return allow or deny based on user's response
    if response.lower() == "y":
        # Allow: tool executes with the original (or modified) input
        return PermissionResultAllow(updated_input=input_data)
    else:
        # Deny: tool doesn't execute, Claude sees the message
        return PermissionResultDeny(message="User denied this action")


async def prompt_stream():
    yield {
        "type": "user",
        "message": {
            "role": "user",
            "content": "Create a test file in /tmp and then delete it",
        },
    }


async def main():
    async for message in query(
        prompt=prompt_stream(),
        options=ClaudeAgentOptions(
            # Before SDK 0.2.140, also register a PreToolUse hook that returns
            # {"continue_": True} to keep the input stream open for can_use_tool
            can_use_tool=can_use_tool,
        ),
    ):
        if isinstance(message, ResultMessage) and message.subtype == "success":
            print(message.result)


asyncio.run(main())
```

```typescript TypeScript theme={null}
import { query } from "@anthropic-ai/claude-agent-sdk";
import * as readline from "readline";

// Helper to prompt user for input in the terminal
function prompt(question: string): Promise<string> {
  const rl = readline.createInterface({
    input: process.stdin,
    output: process.stdout
  });
  return new Promise((resolve) =>
    rl.question(question, (answer) => {
      rl.close();
      resolve(answer);
    })
  );
}

for await (const message of query({
  prompt: "Create a test file in /tmp and then delete it",
  options: {
    canUseTool: async (toolName, input) => {
      // Display the tool request
      console.log(`\nTool: ${toolName}`);
      if (toolName === "Bash") {
        console.log(`Command: ${input.command}`);
        if (input.description) console.log(`Description: ${input.description}`);
      } else {
        console.log(`Input: ${JSON.stringify(input, null, 2)}`);
      }

      // Get user approval
      const response = await prompt("Allow this action? (y/n): ");

      // Return allow or deny based on user's response
      if (response.toLowerCase() === "y") {
        // Allow: tool executes with the original (or modified) input
        return { behavior: "allow", updatedInput: input };
      } else {
        // Deny: tool doesn't execute, Claude sees the message
        return { behavior: "deny", message: "User denied this action" };
      }
    }
  }
})) {
  if ("result" in message) console.log(message.result);
}
```

This example uses a `y/n` flow where any input other than `y` is treated as a denial. In practice, you might build a richer UI that lets users modify the request, provide feedback, or redirect Claude entirely. See [Respond to tool requests](#respond-to-tool-requests) for all the ways you can respond.

### Respond to tool requests

Your callback returns one of two response types:

| Response | Python | TypeScript |
| - | - | - |
| **Allow** | `PermissionResultAllow(updated_input=...)` | `{ behavior: "allow", updatedInput }` |
| **Deny** | `PermissionResultDeny(message=...)` | `{ behavior: "deny", message }` |

When allowing, the tool runs with the input Claude requested unless you return a modified input, `updatedInput` in TypeScript or `updated_input` in Python. Before v2.1.207, Claude Code rejected an allow result that omitted `updatedInput` and denied the tool call with a validation error.

When denying, provide a message explaining why. Claude sees this message and may adjust its approach.

Beyond allowing or denying, you can modify the tool's input or provide context that helps Claude adjust its approach:

* **Approve**: let the tool execute as Claude requested
* **Approve with changes**: modify the input before execution (for example, sanitize paths, add constraints)
* **Approve and remember**: echo a suggested permission rule back so matching calls skip the prompt next time
* **Reject**: block the tool and tell Claude why
* **Suggest alternative**: block but guide Claude toward what the user wants instead
* **Redirect entirely**: use [streaming input](/docs/en/agent-sdk/streaming-vs-single-mode) to send Claude a completely new instruction

The `ask_user` and `askUser` helpers in the following snippets stand in for your application's own prompt UI.

> [tab] Approve
>
> The user approves the action as-is. Pass through the `input` from your callback unchanged and the tool executes exactly as Claude requested.
>
> ```python Python theme={null}
> async def can_use_tool(tool_name, input_data, context):
>     print(f"Claude wants to use {tool_name}")
>     approved = await ask_user("Allow this action?")
>
>     if approved:
>         return PermissionResultAllow(updated_input=input_data)
>     return PermissionResultDeny(message="User declined")
> ```
>
> ```typescript TypeScript theme={null}
> canUseTool: async (toolName, input) => {
>   console.log(`Claude wants to use ${toolName}`);
>   const approved = await askUser("Allow this action?");
>
>   if (approved) {
>     return { behavior: "allow", updatedInput: input };
>   }
>   return { behavior: "deny", message: "User declined" };
> };
> ```

> [tab] Approve with changes
>
> The user approves but wants to modify the request first. You can change the input before the tool executes. Useful for sanitizing parameters, adding constraints, or scoping access.
>
> ```python Python theme={null}
> async def can_use_tool(tool_name, input_data, context):
>     if not await ask_user(f"Allow {tool_name}?"):
>         return PermissionResultDeny(message="User declined")
>
>     if tool_name == "Bash":
>         # User approved, but change /tmp paths to /tmp/sandbox
>         sandboxed_input = {**input_data}
>         sandboxed_input["command"] = input_data["command"].replace(
>             "/tmp", "/tmp/sandbox"
>         )
>         return PermissionResultAllow(updated_input=sandboxed_input)
>     return PermissionResultAllow(updated_input=input_data)
> ```
>
> ```typescript TypeScript theme={null}
> canUseTool: async (toolName, input) => {
>   if (!(await askUser(`Allow ${toolName}?`))) {
>     return { behavior: "deny", message: "User declined" };
>   }
>
>   if (toolName === "Bash") {
>     // User approved, but change /tmp to /tmp/sandbox in the command
>     const sandboxedInput = {
>       ...input,
>       command: (input.command as string).replace(/\/tmp/g, "/tmp/sandbox")
>     };
>     return { behavior: "allow", updatedInput: sandboxedInput };
>   }
>   return { behavior: "allow", updatedInput: input };
> };
> ```

> [tab] Approve and remember
>
> The user approves and doesn't want to be asked again for this kind of call. The third callback argument carries `suggestions`, an array of ready-made [`PermissionUpdate`](/docs/en/agent-sdk/typescript#permissionupdate) entries. Echo one back in `updatedPermissions` to apply it. A suggestion with the `localSettings` destination writes the rule to `.claude/settings.local.json` so future sessions skip the prompt for matching calls.
>
> In TypeScript, skip the always-allow choice for a request whose options carry [`suppressAlwaysAllowRule: true`](/docs/en/agent-sdk/typescript#canusetool). The hint requires Agent SDK v0.3.268 or later, and the Python `context` doesn't carry it.
>
> The Python example requires `claude-agent-sdk` 0.1.80 or later.
>
> ```python Python theme={null}
> async def can_use_tool(tool_name, input_data, context):
>     choice = await ask_user(f"Allow {tool_name}?", ["once", "always", "no"])
>
>     if choice == "always":
>         persist = [
>             s for s in context.suggestions if s.destination == "localSettings"
>         ]
>         return PermissionResultAllow(
>             updated_input=input_data, updated_permissions=persist
>         )
>     if choice == "once":
>         return PermissionResultAllow(updated_input=input_data)
>     return PermissionResultDeny(message="User declined")
> ```
>
> ```typescript TypeScript theme={null}
> canUseTool: async (toolName, input, { suggestions = [] }) => {
>   const choice = await askUser(`Allow ${toolName}?`, ["once", "always", "no"]);
>
>   if (choice === "always") {
>     const persist = suggestions.filter(
>       (s) => s.destination === "localSettings"
>     );
>     return {
>       behavior: "allow",
>       updatedInput: input,
>       updatedPermissions: persist
>     };
>   }
>   if (choice === "once") {
>     return { behavior: "allow", updatedInput: input };
>   }
>   return { behavior: "deny", message: "User declined" };
> };
> ```

> [tab] Reject
>
> The user doesn't want this action to happen. Block the tool and provide a message explaining why. Claude sees this message and may try a different approach.
>
> ```python Python theme={null}
> async def can_use_tool(tool_name, input_data, context):
>     approved = await ask_user(f"Allow {tool_name}?")
>
>     if not approved:
>         return PermissionResultDeny(message="User rejected this action")
>     return PermissionResultAllow(updated_input=input_data)
> ```
>
> ```typescript TypeScript theme={null}
> canUseTool: async (toolName, input) => {
>   const approved = await askUser(`Allow ${toolName}?`);
>
>   if (!approved) {
>     return {
>       behavior: "deny",
>       message: "User rejected this action"
>     };
>   }
>   return { behavior: "allow", updatedInput: input };
> };
> ```

> [tab] Suggest alternative
>
> The user doesn't want this specific action, but has a different idea. Block the tool and include guidance in your message. Claude will read this and decide how to proceed based on your feedback.
>
> ```python Python theme={null}
> async def can_use_tool(tool_name, input_data, context):
>     if tool_name == "Bash" and input_data.get("command", "").startswith("rm "):
>         # User doesn't want to delete, suggest archiving instead
>         return PermissionResultDeny(
>             message="User doesn't want to delete files. They asked if you could compress them into an archive instead."
>         )
>     if not await ask_user(f"Allow {tool_name}?"):
>         return PermissionResultDeny(message="User declined")
>     return PermissionResultAllow(updated_input=input_data)
> ```
>
> ```typescript TypeScript theme={null}
> canUseTool: async (toolName, input) => {
>   if (toolName === "Bash" && (input.command as string).startsWith("rm ")) {
>     // User doesn't want to delete, suggest archiving instead
>     return {
>       behavior: "deny",
>       message:
>         "User doesn't want to delete files. They asked if you could compress them into an archive instead."
>     };
>   }
>   if (!(await askUser(`Allow ${toolName}?`))) {
>     return { behavior: "deny", message: "User declined" };
>   }
>   return { behavior: "allow", updatedInput: input };
> };
> ```

> [tab] Redirect entirely
>
> For a complete change of direction (not just a nudge), use [streaming input](/docs/en/agent-sdk/streaming-vs-single-mode) to send Claude a new instruction directly. This bypasses the current tool request and gives Claude entirely new instructions to follow.

## Handle clarifying questions

When Claude needs more direction on a task with multiple valid approaches, it calls the `AskUserQuestion` tool. This triggers your `canUseTool` callback with `toolName` set to `AskUserQuestion`. The input contains Claude's questions as multiple-choice options, which you display to the user and return their selections.

The following steps show how to handle clarifying questions:

**1. Pass a canUseTool callback**

Pass a `canUseTool` callback in your query options. By default, `AskUserQuestion` is available. If you specify a `tools` array to restrict Claude's capabilities (for example, a read-only agent with only `Read`, `Glob`, and `Grep`), include `AskUserQuestion` in that array. Otherwise, Claude won't be able to ask clarifying questions:

```python Python theme={null}
async for message in query(
    prompt="Analyze this codebase",
    options=ClaudeAgentOptions(
        # Include AskUserQuestion in your tools list
        tools=["Read", "Glob", "Grep", "AskUserQuestion"],
        can_use_tool=can_use_tool,
    ),
):
    print(message)
```

```typescript TypeScript theme={null}
for await (const message of query({
  prompt: "Analyze this codebase",
  options: {
    // Include AskUserQuestion in your tools list
    tools: ["Read", "Glob", "Grep", "AskUserQuestion"],
    canUseTool: async (toolName, input) => {
      // Placeholder that approves every call. The Detect AskUserQuestion step replaces it.
      return { behavior: "allow", updatedInput: input };
    }
  }
})) {
  console.log(message);
}
```

**2. Detect AskUserQuestion**

In your callback, check if `toolName` equals `AskUserQuestion` to handle it differently from other tools:

```python Python theme={null}
async def can_use_tool(tool_name: str, input_data: dict, context):
    if tool_name == "AskUserQuestion":
        # Your implementation to collect answers from the user
        return await handle_clarifying_questions(input_data)
    # Handle other tools normally
    return await prompt_for_approval(tool_name, input_data)
```

```typescript TypeScript theme={null}
canUseTool: async (toolName, input) => {
  if (toolName === "AskUserQuestion") {
    // Your implementation to collect answers from the user
    return handleClarifyingQuestions(input);
  }
  // Handle other tools normally
  return promptForApproval(toolName, input);
};
```

**3. Parse the question input**

The input contains Claude's questions in a `questions` array. Each question has a `question` (the text to display), `options` (the choices), and `multiSelect` (whether multiple selections are allowed):

```json theme={null}
{
  "questions": [
    {
      "question": "How should I format the output?",
      "header": "Format",
      "options": [
        { "label": "Summary", "description": "Brief overview" },
        { "label": "Detailed", "description": "Full explanation" }
      ],
      "multiSelect": false
    },
    {
      "question": "Which sections should I include?",
      "header": "Sections",
      "options": [
        { "label": "Introduction", "description": "Opening context" },
        { "label": "Conclusion", "description": "Final summary" }
      ],
      "multiSelect": true
    }
  ]
}
```

See [Question format](#question-format) for full field descriptions.

**4. Collect answers from the user**

Present the questions to the user and collect their selections.

**5. Return answers to Claude**

Build the `answers` object as a record where each key is the `question` text and each value is the selected option's `label`:

| From the question object | Use as |
| - | - |
| `question` field (for example, `"How should I format the output?"`) | Key |
| Selected option's `label` field (for example, `"Summary"`) | Value |

For multi-select questions, pass an array of labels or join them with `", "`. If you [support free-text input](#support-free-text-input), use the user's custom text as the value.

```python Python theme={null}
return PermissionResultAllow(
    updated_input={
        "questions": input_data.get("questions", []),
        "answers": {
            "How should I format the output?": "Summary",
            "Which sections should I include?": ["Introduction", "Conclusion"],
        },
    }
)
```

```typescript TypeScript theme={null}
return {
  behavior: "allow",
  updatedInput: {
    questions: input.questions,
    answers: {
      "How should I format the output?": "Summary",
      "Which sections should I include?": "Introduction, Conclusion"
    }
  }
};
```

### Question format

The input contains Claude's generated questions in a `questions` array. Each question has these fields:

| Field | Description |
| - | - |
| `question` | The full question text to display |
| `header` | Short label for the question (max 12 characters) |
| `options` | Array of 2-4 choices, each with `label` and `description`. TypeScript: optionally `preview`. See [Option previews](#option-previews-typescript). |
| `multiSelect` | If `true`, users can select multiple options |

The structure your callback receives:

```json theme={null}
{
  "questions": [
    {
      "question": "How should I format the output?",
      "header": "Format",
      "options": [
        { "label": "Summary", "description": "Brief overview of key points" },
        { "label": "Detailed", "description": "Full explanation with examples" }
      ],
      "multiSelect": false
    }
  ]
}
```

#### Option previews (TypeScript)

`toolConfig.askUserQuestion.previewFormat` adds a `preview` field to each option so your app can show a visual mockup alongside the label. Without this setting, Claude does not generate previews and the field is absent.

| `previewFormat` | `preview` contains |
| :- | :- |
| unset (default) | Field is absent. Claude does not generate previews. |
| `"markdown"` | ASCII art and fenced code blocks |
| `"html"` | A styled `<div>` fragment (the SDK rejects `<script>`, `<style>`, and `<!DOCTYPE>` before your callback runs) |

The format applies to all questions in the session. Claude includes `preview` on options where a visual comparison helps (layout choices, color schemes) and omits it where one wouldn't (yes/no confirmations, text-only choices). Check for `undefined` before rendering.

```typescript theme={null}
import { query } from "@anthropic-ai/claude-agent-sdk";

for await (const message of query({
  prompt: "Help me choose a card layout",
  options: {
    toolConfig: {
      askUserQuestion: { previewFormat: "html" }
    },
    canUseTool: async (toolName, input) => {
      // input.questions[].options[].preview is an HTML string or undefined
      return { behavior: "allow", updatedInput: input };
    }
  }
})) {
  // ...
}
```

An option with an HTML preview:

```json theme={null}
{
  "label": "Compact",
  "description": "Title and metric value only",
  "preview": "<div style=\"padding:12px;border:1px solid #ddd;border-radius:8px\"><div style=\"font-size:12px;color:#666\">Active users</div><div style=\"font-size:28px;font-weight:600\">1,284</div></div>"
}
```

### Response format

Return an `answers` object mapping each question's `question` field to the selected option's `label`:

| Field | Description |
| - | - |
| `questions` | Pass through the original questions array (required for tool processing) |
| `answers` | Object where keys are question text and values are selected labels |
| `response` | Optional freeform reply the user typed instead of answering the structured questions |

For multi-select questions, pass an array of labels or join them with `", "`. For per-question free text such as an "Other" option, put the user's text in `answers[question]` as shown in [Support free-text input](#support-free-text-input). Set `response` only when your UI lets the user dismiss the question card and type a general reply that isn't an answer to any specific question. When `response` is set, Claude receives "The user responded: …" instead of the per-question answer list.

```jsonc theme={null}
{
  "questions": [
    // ...
  ],
  "answers": {
    "How should I format the output?": "Summary",
    "Which sections should I include?": ["Introduction", "Conclusion"]
  }
}
```

#### Support free-text input

Claude's predefined options won't always cover what users want. To let users type their own answer, display an additional "Other" choice after Claude's options that accepts text input. Use the user's custom text as the answer value (not the word "Other").

See the [complete example](#complete-example) below for a full implementation.

### Complete example

This example handles Claude's clarifying questions in a terminal application with the following steps:

1. **Route the request**: The `canUseTool` callback checks if the tool name is `"AskUserQuestion"` and routes to a dedicated handler
2. **Display questions**: The handler loops through the `questions` array and prints each question with numbered options
3. **Collect input**: The user can enter a number to select an option, or type free text directly (for example, "jquery", "i don't know")
4. **Map answers**: The code checks if input is numeric (uses the option's label) or free text (uses the text directly)
5. **Return to Claude**: The response includes both the original `questions` array and the `answers` mapping

Save the TypeScript version as `ask.ts` and run it with `npx tsx ask.ts`, or save the Python version as `ask.py` and run it with `python ask.py`.

```python Python theme={null}
import asyncio

from claude_agent_sdk import ClaudeAgentOptions, ResultMessage, query
from claude_agent_sdk.types import PermissionResultAllow


def parse_response(response: str, options: list) -> str:
    """Parse user input as option number(s) or free text."""
    try:
        indices = [int(s.strip()) - 1 for s in response.split(",")]
        labels = [options[i]["label"] for i in indices if 0 <= i < len(options)]
        return ", ".join(labels) if labels else response
    except ValueError:
        return response


async def handle_ask_user_question(input_data: dict) -> PermissionResultAllow:
    """Display Claude's questions and collect user answers."""
    answers = {}

    for q in input_data.get("questions", []):
        print(f"\n{q['header']}: {q['question']}")

        options = q["options"]
        for i, opt in enumerate(options):
            print(f"  {i + 1}. {opt['label']} - {opt['description']}")
        if q.get("multiSelect"):
            print("  (Enter numbers separated by commas, or type your own answer)")
        else:
            print("  (Enter a number, or type your own answer)")

        response = input("Your choice: ").strip()
        answers[q["question"]] = parse_response(response, options)

    return PermissionResultAllow(
        updated_input={
            "questions": input_data.get("questions", []),
            "answers": answers,
        }
    )


async def can_use_tool(
    tool_name: str, input_data: dict, context
) -> PermissionResultAllow:
    # Route AskUserQuestion to our question handler
    if tool_name == "AskUserQuestion":
        return await handle_ask_user_question(input_data)
    # Auto-approve other tools for this example
    return PermissionResultAllow(updated_input=input_data)


async def prompt_stream():
    yield {
        "type": "user",
        "message": {
            "role": "user",
            "content": "Help me decide on the tech stack for a new mobile app",
        },
    }


async def main():
    async for message in query(
        prompt=prompt_stream(),
        options=ClaudeAgentOptions(
            # Before SDK 0.2.140, also register a PreToolUse hook that returns
            # {"continue_": True} to keep the input stream open for can_use_tool
            can_use_tool=can_use_tool,
        ),
    ):
        if isinstance(message, ResultMessage) and message.subtype == "success":
            print(message.result)


asyncio.run(main())
```

```typescript TypeScript theme={null}
import { query } from "@anthropic-ai/claude-agent-sdk";
import type { PermissionResult } from "@anthropic-ai/claude-agent-sdk";
import * as readline from "readline/promises";

// Helper to prompt user for input in the terminal
async function prompt(question: string): Promise<string> {
  const rl = readline.createInterface({ input: process.stdin, output: process.stdout });
  const answer = await rl.question(question);
  rl.close();
  return answer;
}

// Parse user input as option number(s) or free text
function parseResponse(response: string, options: any[]): string {
  const indices = response.split(",").map((s) => parseInt(s.trim()) - 1);
  const labels = indices
    .filter((i) => !isNaN(i) && i >= 0 && i < options.length)
    .map((i) => options[i].label);
  return labels.length > 0 ? labels.join(", ") : response;
}

// Display Claude's questions and collect user answers
async function handleAskUserQuestion(input: any): Promise<PermissionResult> {
  const answers: Record<string, string> = {};

  for (const q of input.questions) {
    console.log(`\n${q.header}: ${q.question}`);

    const options = q.options;
    options.forEach((opt: any, i: number) => {
      console.log(`  ${i + 1}. ${opt.label} - ${opt.description}`);
    });
    if (q.multiSelect) {
      console.log("  (Enter numbers separated by commas, or type your own answer)");
    } else {
      console.log("  (Enter a number, or type your own answer)");
    }

    const response = (await prompt("Your choice: ")).trim();
    answers[q.question] = parseResponse(response, options);
  }

  // Return the answers to Claude (must include original questions)
  return {
    behavior: "allow",
    updatedInput: { questions: input.questions, answers }
  };
}

async function main() {
  for await (const message of query({
    prompt: "Help me decide on the tech stack for a new mobile app",
    options: {
      canUseTool: async (toolName, input) => {
        // Route AskUserQuestion to our question handler
        if (toolName === "AskUserQuestion") {
          return handleAskUserQuestion(input);
        }
        // Auto-approve other tools for this example
        return { behavior: "allow", updatedInput: input };
      }
    }
  })) {
    if ("result" in message) console.log(message.result);
  }
}

main();
```

## Limitations

* **Subagents**: `AskUserQuestion` is not currently available in subagents spawned via the Agent tool
* **Question limits**: each `AskUserQuestion` call supports 1-4 questions with 2-4 options each
* **Your own questions**: Claude generates the questions and options. To ask users something yourself, ask from your application logic

## Other ways to get user input

The `canUseTool` callback and `AskUserQuestion` tool cover most approval and clarification scenarios, but the SDK offers other ways to get input from users:

### Streaming input

Use [streaming input](/docs/en/agent-sdk/streaming-vs-single-mode) when you need to:

* **Interrupt the agent mid-task**: send a cancel signal or change direction while Claude is working
* **Provide additional context**: add information Claude needs without waiting for it to ask
* **Build chat interfaces**: let users send follow-up messages during long-running operations

### Custom tools

Use [custom tools](/docs/en/agent-sdk/custom-tools) when you need to:

* **Collect structured input**: build forms, wizards, or multi-step workflows that go beyond `AskUserQuestion`'s multiple-choice format
* **Integrate external approval systems**: connect to existing ticketing, workflow, or approval platforms
* **Implement domain-specific interactions**: create tools tailored to your application's needs, like code review interfaces or deployment checklists

## Related resources

* [Configure permissions](/docs/en/agent-sdk/permissions): set up permission modes and rules
* [Control execution with hooks](/docs/en/agent-sdk/hooks): run custom code at key points in the agent lifecycle
* [TypeScript SDK reference](/docs/en/agent-sdk/typescript#canusetool): full canUseTool API documentation